---
title: Audit Claude Tag settings
url: https://platform.claude.com/docs/en/manage-claude/claude-tag-api/audit
description: See which settings apply in each channel, where each comes from, and where Bundles are attached.
featureMetadata:
  status: beta
  betaHeader: experimental-claude-tag-2026-10-21
---

> **Beta:** The Claude Tag API is available to Claude Enterprise organizations only.

A channel’s settings can come from the channel, its workspace, or your Slack defaults (the organization-wide values set in claude.ai). The [Claude Tag API](https://platform.claude.com/docs/en/manage-claude/claude-tag-api) combines those levels and names where each value comes from, so you can check that Claude follows your policy. It also shows where each [Claude Tag Bundle](https://platform.claude.com/docs/en/manage-claude/claude-tag-api/bundles), a named set of access such as connectors and repositories, is attached.

## When to audit Claude Tag settings

Audit Claude Tag settings when you:

* Can’t tell why Claude behaves as it does in one channel
* Need to know where access to a sensitive system is attached
* Must report how Claude is configured in every channel

To check channels against configuration that you keep, [sync settings from version control](https://platform.claude.com/docs/en/manage-claude/claude-tag-api/settings#sync). To find out who changed a setting, use [Claude Tag Activity Feed events](https://platform.claude.com/docs/en/manage-claude/claude-tag-api/activity-feed-events).

## Read what applies in a channel

Read a channel with `include_inherited` (java, php: `includeInherited`; csharp, go: `IncludeInherited`) set to `true` to get the settings that apply in it.

The samples need the Enterprise Admin API key from the [Claude Tag API prerequisites](https://platform.claude.com/docs/en/manage-claude/claude-tag-api#prerequisites) in `ANTHROPIC_API_KEY`. An audit needs only the `read:claude_tag` scope.

Get the channel’s `slch_` ID from a [lookup by Slack ID](https://platform.claude.com/docs/en/manage-claude/claude-tag-api/channel-rules#lookups). In an Enterprise Grid, also try the Grid’s ID. If nothing is found, [read the workspace](https://platform.claude.com/docs/en/manage-claude/claude-tag-api/channel-rules#workspace-object) with inherited values instead. This request reads a channel:

<CodeGroup>
  ```bash cURL
  curl "https://api.anthropic.com/v1/organizations/claude_tag/slack_channels/slch_011CZkZmRt4vNq8sHbYw2KdX?include_inherited=true" \
    -H "x-api-key: $ANTHROPIC_API_KEY" \
    -H "anthropic-version: 2026-10-21" \
    -H "anthropic-beta: experimental-claude-tag-2026-10-21"
  ```

  ```bash CLI
  ant beta:organization:claude-tag:slack-channels retrieve \
    --id slch_011CZkZmRt4vNq8sHbYw2KdX \
    --include-inherited
  ```

  ```python Python
  client = anthropic.Anthropic()

  channel = client.beta.organization.claude_tag.slack_channels.retrieve(
      "slch_011CZkZmRt4vNq8sHbYw2KdX",
      include_inherited=True,
  )

  print(channel.settings.instructions)
  ```

  ```typescript TypeScript
  const client = new Anthropic();

  const channel = await client.beta.organization.claudeTag.slackChannels.retrieve(
    "slch_011CZkZmRt4vNq8sHbYw2KdX",
    { include_inherited: true }
  );

  console.log(channel.settings.instructions);
  ```

  ```csharp C#
  AnthropicClient client = new();

  var channel = await client.Beta.Organization.ClaudeTag.SlackChannels.Retrieve(
      "slch_011CZkZmRt4vNq8sHbYw2KdX",
      new() { IncludeInherited = true }
  );

  Console.WriteLine(channel.Settings.Instructions);
  ```

  ```go Go
  client := anthropic.NewClient()

  channel, err := client.Beta.Organization.ClaudeTag.SlackChannels.Get(
  	context.Background(),
  	"slch_011CZkZmRt4vNq8sHbYw2KdX",
  	anthropic.BetaOrganizationClaudeTagSlackChannelGetParams{
  		IncludeInherited: anthropic.Bool(true),
  	},
  )
  if err != nil {
  	log.Fatal(err)
  }

  fmt.Println(channel.Settings.Instructions)
  ```

  ```java Java
  import com.anthropic.models.beta.organization.claudetag.slackchannels.SlackChannelRetrieveParams;

  void main() {
      AnthropicClient client = AnthropicOkHttpClient.fromEnv();

      var params = SlackChannelRetrieveParams.builder()
          .includeInherited(true)
          .build();
      var channel = client.beta().organization().claudeTag().slackChannels()
          .retrieve("slch_011CZkZmRt4vNq8sHbYw2KdX", params);

      IO.println(channel.settings().instructions().orElse(null));
  }
  ```

  ```php PHP
  $client = new Client();

  $channel = $client->beta->organization->claudeTag->slackChannels->retrieve(
      id: 'slch_011CZkZmRt4vNq8sHbYw2KdX',
      includeInherited: true,
  );

  echo "{$channel->settings->instructions}\n";
  ```

  ```ruby Ruby
  client = Anthropic::Client.new

  channel_id = "slch_011CZkZmRt4vNq8sHbYw2KdX"
  channel = client.beta.organization.claude_tag.slack_channels.retrieve(channel_id, include_inherited: true)

  puts channel.settings.instructions
  ```

  ```rust Rust
  // cargo add anthropic --features admin
  let client = Client::from_env()?;

  let params =
      SlackChannelRetrieveParams::new("slch_011CZkZmRt4vNq8sHbYw2KdX").include_inherited(true);
  let channel = client
      .beta()
      .organization()
      .claude_tag()
      .slack_channels()
      .retrieve(params)
      .await?;

  println!(
      "{}",
      channel.settings.instructions.as_deref().unwrap_or("none")
  );
  ```
</CodeGroup>

In this response, the Slack defaults set instructions, the workspace turns Claude off, and the channel sets a model:

```json Response
{
  "type": "slack_channel",
  "id": "slch_011CZkZmRt4vNq8sHbYw2KdX",
  "slack": {
    "workspace_id": "T01ABCD2EFG",
    "channel_id": "C05HJKL6MNP"
  },
  "settings": {
    "enabled": false,
    "instructions": "Be brief.",
    "model": "claude-opus-5-6",
    "environment_id": null,
    "guest_policy": { "type": "restrict" },
    "reply_mode": null
  },
  "sources": {
    "enabled": {
      "type": "slack_workspace",
      "slack_workspace_id": "slws_011CZkZnWa7xPc3uJfZe5LgT"
    },
    "instructions": [{ "type": "slack_default" }],
    "model": {
      "type": "slack_channel",
      "slack_channel_id": "slch_011CZkZmRt4vNq8sHbYw2KdX"
    },
    "environment_id": { "type": "default" },
    "guest_policy": { "type": "default" },
    "reply_mode": { "type": "default" }
  },
  "created_at": "2026-10-19T16:20:05Z",
  "updated_at": "2026-10-19T16:24:38Z"
}
```

To tell a channel’s own value from an inherited one, check its [source type](https://platform.claude.com/docs/en/manage-claude/claude-tag-api/setting-values#source-types) in `sources`. The type `slack_default` means your Slack defaults, and `default` means the built-in value, because no level sets one. Instructions join every level’s text, so their source is a list.

No endpoint lists the Bundles of one channel or workspace, so also [see where a Bundle is attached](https://platform.claude.com/docs/en/manage-claude/claude-tag-api/audit#bundle-attachments).

## See where a Bundle is attached

A Bundle’s targets are its attachments to channels and workspaces. To list them, send the ID that you get when you [find a Bundle](https://platform.claude.com/docs/en/manage-claude/claude-tag-api/bundles#list-bundles):

<CodeGroup>
  ```bash cURL
  curl "https://api.anthropic.com/v1/organizations/claude_tag/bundles/capp_011CZkZjLP1cWxj5EtMmdgbq/targets" \
    -H "x-api-key: $ANTHROPIC_API_KEY" \
    -H "anthropic-version: 2026-10-21" \
    -H "anthropic-beta: experimental-claude-tag-2026-10-21"
  ```

  ```bash CLI
  ant beta:organization:claude-tag:bundles:targets list \
    --bundle-id capp_011CZkZjLP1cWxj5EtMmdgbq
  ```

  ```python Python
  client = anthropic.Anthropic()

  targets = client.beta.organization.claude_tag.bundles.targets.list(
      "capp_011CZkZjLP1cWxj5EtMmdgbq"
  )

  # Automatically fetches more pages as needed.
  for target in targets:
      print(f"{target.id}: {target.type}")
  ```

  ```typescript TypeScript
  const client = new Anthropic();

  const targets = await client.beta.organization.claudeTag.bundles.targets.list(
    "capp_011CZkZjLP1cWxj5EtMmdgbq"
  );

  for await (const target of targets) {
    console.log(`${target.id}: ${target.type}`);
  }
  ```

  ```csharp C#
  AnthropicClient client = new();

  var page = await client.Beta.Organization.ClaudeTag.Bundles.Targets.List(
      "capp_011CZkZjLP1cWxj5EtMmdgbq"
  );

  await foreach (var target in page.Paginate())
  {
      Console.WriteLine($"{target.ID}: {target.Type.Raw()}");
  }
  ```

  ```go Go
  client := anthropic.NewClient()

  targets := client.Beta.Organization.ClaudeTag.Bundles.Targets.ListAutoPaging(
  	context.Background(),
  	"capp_011CZkZjLP1cWxj5EtMmdgbq",
  	anthropic.BetaOrganizationClaudeTagBundleTargetListParams{},
  )

  for targets.Next() {
  	target := targets.Current()
  	fmt.Printf("%s: %s\n", target.ID, target.Type)
  }
  if err := targets.Err(); err != nil {
  	log.Fatal(err)
  }
  ```

  ```java Java
  AnthropicClient client = AnthropicOkHttpClient.fromEnv();

  var targets = client.beta().organization().claudeTag().bundles().targets()
      .list("capp_011CZkZjLP1cWxj5EtMmdgbq");

  for (var target : targets.autoPager()) {
      IO.println(target.id() + ": " + target.type().asString());
  }
  ```

  ```php PHP
  $client = new Client();

  $targets = $client->beta->organization->claudeTag->bundles->targets->list(
      bundleID: 'capp_011CZkZjLP1cWxj5EtMmdgbq',
  );

  // Automatically fetches more pages as needed.
  foreach ($targets->pagingEachItem() as $target) {
      echo "{$target->id}: {$target->type}\n";
  }
  ```

  ```ruby Ruby
  client = Anthropic::Client.new

  bundle_id = "capp_011CZkZjLP1cWxj5EtMmdgbq"
  page = client.beta.organization.claude_tag.bundles.targets.list(bundle_id)

  page.auto_paging_each do |target|
    puts "#{target.id}: #{target.type}"
  end
  ```

  ```rust Rust
  let client = Client::from_env()?;

  let mut targets = client
      .beta()
      .organization()
      .claude_tag()
      .bundles()
      .targets()
      .list("capp_011CZkZjLP1cWxj5EtMmdgbq")
      .auto_pager();

  // Automatically fetches more pages as needed.
  while let Some(target) = targets.try_next().await? {
      println!("{}: {}", target.id().unwrap_or("none"), target.kind());
  }
  ```
</CodeGroup>

In the response, a workspace target also covers the workspace’s channels:

```json Response
{
  "data": [
    {
      "type": "slack_channel",
      "id": "btgt_011CZkZpBv9yQd6wKhAr8MnU1CZkZwPd5fSj8tMxUr3ZcH",
      "slack_channel_id": "slch_011CZkZmRt4vNq8sHbYw2KdX",
      "created_at": "2026-10-19T16:21:44Z"
    },
    {
      "type": "slack_workspace",
      "id": "btgt_011CZkZuMc3dVk7xQpGw9StZ1CZkZxRe6gTk9uNyVs4adJ",
      "slack_workspace_id": "slws_011CZkZnWa7xPc3uJfZe5LgT",
      "created_at": "2026-09-12T08:17:02Z"
    }
  ],
  "next_page": null
}
```

The [list is paginated](https://platform.claude.com/docs/en/manage-claude/claude-tag-api/rules-and-limits#pagination). Targets don’t show [all of Claude’s access](https://platform.claude.com/docs/en/manage-claude/claude-tag-api/audit#considerations).

## Audit every channel

To check your organization against your policy, follow these steps and read [every page of each list](https://platform.claude.com/docs/en/manage-claude/claude-tag-api/rules-and-limits#pagination):

1. Call [List Slack Workspaces](https://platform.claude.com/docs/en/api/beta/organization/claude_tag/slack_workspaces/list) with `include_inherited` (java, php: `includeInherited`; csharp, go: `IncludeInherited`) set to `true`.
2. For each workspace, call [List Slack Channels](https://platform.claude.com/docs/en/api/beta/organization/claude_tag/slack_channels/list) the same way. Send Slack’s own ID for the workspace from its `slack.workspace_id` (java: `slack.workspaceId`; php: `slack.workspaceID`; csharp, go: `Slack.WorkspaceID`), not its `slws_` ID.
3. If your organization connected a Slack Enterprise Grid, also list the [channels stored under the Grid’s ID](https://platform.claude.com/docs/en/manage-claude/claude-tag-api/channel-rules#grid-channels).
4. Call [List Bundles](https://platform.claude.com/docs/en/api/beta/organization/claude_tag/bundles/list) and list each Bundle’s targets.
5. Match each target’s `slch_` ID to a channel, or its `slws_` ID to a workspace and that workspace’s channels.
6. Check claude.ai for [access and channels that the lists leave out](https://platform.claude.com/docs/en/manage-claude/claude-tag-api/audit#considerations).
7. Flag the settings and access that your policy forbids. For example, flag an unapproved channel where Claude is on or a [guest policy](https://platform.claude.com/docs/en/manage-claude/claude-tag-api/setting-values#guest-policy) of `allow`.

If any request fails, find the fix in [Claude Tag API troubleshooting](https://platform.claude.com/docs/en/manage-claude/claude-tag-api/troubleshooting).

## Considerations

An audit through the Claude Tag API has these gaps:

* **Targets show only channels and workspaces:** Check claude.ai for Bundles attached to anything else, such as your Slack defaults or a [rule that covers many channels](https://claude.com/docs/claude-tag/admins/attach-to-scope#attach-a-bundle-to-channels-by-name).
* **Some Bundles aren’t listed:** The API leaves out [Bundles that Claude Tag manages](https://platform.claude.com/docs/en/manage-claude/claude-tag-api/bundle-rules-and-limits#claude-tag-managed), such as one that it creates for a channel.
* **Some channels aren’t listed:** Lists hold only [channels that are set up](https://platform.claude.com/docs/en/manage-claude/claude-tag-api/channel-rules#set-up-and-ownership). Any other channel stores no settings, so it follows its workspace.
* **Some Grid workspaces aren’t listed:** Check claude.ai for any that [aren’t set up](https://platform.claude.com/docs/en/manage-claude/claude-tag-api/channel-rules#grid-workspaces-not-set-up).
* **Shared channels can differ:** In a [channel shared across Grid workspaces](https://claude.com/docs/claude-tag/admins/restrict-access#channels-shared-across-workspaces-in-your-enterprise-grid), Claude might use only your Slack defaults, whatever the API returns. Claude can also be on because it’s turned on for [the same channel under another workspace](https://platform.claude.com/docs/en/manage-claude/claude-tag-api/setting-values#grid-inheritance). Sharing a channel with another workspace also [changes which Bundles apply there](https://claude.com/docs/claude-tag/admins/attach-to-scope#attach-to-a-channel).

## Reference

<CardGroup cols={2}>
  <Card title="Claude Tag endpoints" icon="code-brackets" href="https://platform.claude.com/docs/en/api/beta/organization/claude_tag">
    Look up each endpoint’s parameters and responses
  </Card>

  <Card title="Claude Tag setting values and inheritance" icon="sliders" href="https://platform.claude.com/docs/en/manage-claude/claude-tag-api/setting-values">
    Look up each setting’s values, limits, and inheritance rule
  </Card>

  <Card title="Claude Tag channel and workspace rules" icon="book" href="https://platform.claude.com/docs/en/manage-claude/claude-tag-api/channel-rules">
    Look up setup, removal, and Enterprise Grid rules
  </Card>

  <Card title="Claude Tag API rules and limits" icon="list" href="https://platform.claude.com/docs/en/manage-claude/claude-tag-api/rules-and-limits">
    Look up scopes, IDs, pagination, and rate limits
  </Card>
</CardGroup>