---
title: Change Claude Tag settings
url: https://platform.claude.com/docs/en/manage-claude/claude-tag-api/settings
description: Change or clear Claude Tag settings on Slack channels and workspaces, turn Claude on only in approved channels, and sync settings from version control.
featureMetadata:
  status: beta
  betaHeader: experimental-claude-tag-2026-10-21
---

> **Beta:** The Claude Tag API is available to Claude Enterprise organizations only.

Claude Tag settings control whether Claude is on in Slack and how it behaves, such as its instructions and model. Change them with the [Claude Tag API](https://platform.claude.com/docs/en/manage-claude/claude-tag-api) to fit Claude to each team without editing each channel in claude.ai.

## When to adjust Claude Tag settings

Adjust Claude Tag settings when you:

* Need Claude on or off in one channel
* Want the same behavior across a workspace’s channels
* Must approve each channel before Claude answers there
* Keep your Slack configuration in a repository

By default, a channel [inherits its settings](https://platform.claude.com/docs/en/manage-claude/claude-tag-api/setting-values#inheritance) from its workspace and your organization’s Slack defaults, which an organization owner sets in claude.ai. Leave a setting alone when the channel should follow them.

If you already use Terraform, [manage Claude Tag with Terraform](https://platform.claude.com/docs/en/manage-claude/claude-tag-api/terraform) instead.

## Change a channel’s settings

Find the channel’s `slch_` ID and send only the settings to change. The samples need the Enterprise Admin API key from the [Claude Tag API prerequisites](https://platform.claude.com/docs/en/manage-claude/claude-tag-api#prerequisites) in `ANTHROPIC_API_KEY`.

<Steps>
  <Step title="Find the channel">
    List channels, filtered by Slack’s own IDs for the workspace and the channel:

    <CodeGroup>
      ```bash cURL
      curl "https://api.anthropic.com/v1/organizations/claude_tag/slack_channels?slack_workspace_id=T01ABCD2EFG&slack_channel_id=C05HJKL6MNP" \
        -H "x-api-key: $ANTHROPIC_API_KEY" \
        -H "anthropic-version: 2026-10-21" \
        -H "anthropic-beta: experimental-claude-tag-2026-10-21"
      ```

      ```bash CLI
      ant beta:organization:claude-tag:slack-channels list \
        --slack-workspace-id T01ABCD2EFG \
        --slack-channel-id C05HJKL6MNP
      ```

      ```python Python
      client = anthropic.Anthropic()

      page = client.beta.organization.claude_tag.slack_channels.list(
          slack_workspace_id="T01ABCD2EFG",
          slack_channel_id="C05HJKL6MNP",
      )

      for channel in page.data:
          print(channel.id)
      ```

      ```typescript TypeScript
      const client = new Anthropic();

      const page = await client.beta.organization.claudeTag.slackChannels.list({
        slack_workspace_id: "T01ABCD2EFG",
        slack_channel_id: "C05HJKL6MNP"
      });

      for (const channel of page.data) {
        console.log(channel.id);
      }
      ```

      ```csharp C#
      AnthropicClient client = new();

      var page = await client.Beta.Organization.ClaudeTag.SlackChannels.List(
          new() { SlackWorkspaceID = "T01ABCD2EFG", SlackChannelID = "C05HJKL6MNP" }
      );

      foreach (var channel in page.Items)
      {
          Console.WriteLine(channel.ID);
      }
      ```

      ```go Go
      client := anthropic.NewClient()

      page, err := client.Beta.Organization.ClaudeTag.SlackChannels.List(
      	context.Background(),
      	anthropic.BetaOrganizationClaudeTagSlackChannelListParams{
      		SlackWorkspaceID: "T01ABCD2EFG",
      		SlackChannelID:   anthropic.String("C05HJKL6MNP"),
      	},
      )
      if err != nil {
      	log.Fatal(err)
      }

      for _, channel := range page.Data {
      	fmt.Println(channel.ID)
      }
      ```

      ```java Java
      import com.anthropic.models.beta.organization.claudetag.slackchannels.SlackChannelListParams;

      void main() {
          AnthropicClient client = AnthropicOkHttpClient.fromEnv();

          var params = SlackChannelListParams.builder()
              .slackWorkspaceId("T01ABCD2EFG")
              .slackChannelId("C05HJKL6MNP")
              .build();
          var page = client.beta().organization().claudeTag().slackChannels().list(params);

          for (var channel : page.items()) {
              IO.println(channel.id());
          }
      }
      ```

      ```php PHP
      $client = new Client();

      $channels = $client->beta->organization->claudeTag->slackChannels->list(
          slackWorkspaceID: 'T01ABCD2EFG',
          slackChannelID: 'C05HJKL6MNP',
      );

      foreach ($channels->getItems() as $channel) {
          echo "{$channel->id}\n";
      }
      ```

      ```ruby Ruby
      client = Anthropic::Client.new

      page = client.beta.organization.claude_tag.slack_channels.list(
        slack_workspace_id: "T01ABCD2EFG",
        slack_channel_id: "C05HJKL6MNP"
      )

      page.data&.each do |channel|
        puts channel.id
      end
      ```

      ```rust Rust
      // cargo add anthropic --features admin
      let client = Client::from_env()?;

      let params = SlackChannelListParams::new("T01ABCD2EFG").slack_channel_id("C05HJKL6MNP");
      let page = client
          .beta()
          .organization()
          .claude_tag()
          .slack_channels()
          .list(params)
          .await?;

      for channel in page {
          println!("{}", channel.id);
      }
      ```
    </CodeGroup>

    Store the returned channel’s ID, which starts with `slch_`.

    If the list is empty, [set up the channel](https://platform.claude.com/docs/en/manage-claude/claude-tag-api#basic-usage) to give it an ID. In a Slack Enterprise Grid, first look for the channel [under the Grid’s ID](https://platform.claude.com/docs/en/manage-claude/claude-tag-api/channel-rules#grid-channels). For a `404`, see [Lookups by Slack ID](https://platform.claude.com/docs/en/manage-claude/claude-tag-api/channel-rules#lookups).
  </Step>

  <Step title="Update the channel">
    <Warning>
      Changing a channel’s [guest policy](https://platform.claude.com/docs/en/manage-claude/claude-tag-api/setting-values#guest-policy), which sets what Claude does while a Slack guest is present, can end Claude’s [running sessions](https://claude.com/docs/claude-tag/concepts/glossary#session) there.
    </Warning>

    Send the `slch_` ID and the settings to change. This request sets `enabled` (csharp, go: `Enabled`) to `false`, which turns Claude off, and leaves the other settings as they are:

    <CodeGroup>
      ```bash cURL
      curl -X POST "https://api.anthropic.com/v1/organizations/claude_tag/slack_channels/slch_011CZkZmRt4vNq8sHbYw2KdX" \
        -H "content-type: application/json" \
        -H "x-api-key: $ANTHROPIC_API_KEY" \
        -H "anthropic-version: 2026-10-21" \
        -H "anthropic-beta: experimental-claude-tag-2026-10-21" \
        -d '{"settings": {"enabled": false}}'
      ```

      ```bash CLI
      ant beta:organization:claude-tag:slack-channels update \
        --id slch_011CZkZmRt4vNq8sHbYw2KdX \
        --settings '{enabled: false}'
      ```

      ```python Python
      client = anthropic.Anthropic()

      channel = client.beta.organization.claude_tag.slack_channels.update(
          "slch_011CZkZmRt4vNq8sHbYw2KdX",
          settings={"enabled": False},
      )

      print(channel.settings.enabled)
      ```

      ```typescript TypeScript
      const client = new Anthropic();

      const channel = await client.beta.organization.claudeTag.slackChannels.update(
        "slch_011CZkZmRt4vNq8sHbYw2KdX",
        { settings: { enabled: false } }
      );

      console.log(channel.settings.enabled);
      ```

      ```csharp C#
      AnthropicClient client = new();

      var channel = await client.Beta.Organization.ClaudeTag.SlackChannels.Update(
          "slch_011CZkZmRt4vNq8sHbYw2KdX",
          new() { Settings = new() { Enabled = false } }
      );

      Console.WriteLine(channel.Settings.Enabled);
      ```

      ```go Go
      client := anthropic.NewClient()

      channel, err := client.Beta.Organization.ClaudeTag.SlackChannels.Update(
      	context.Background(),
      	"slch_011CZkZmRt4vNq8sHbYw2KdX",
      	anthropic.BetaOrganizationClaudeTagSlackChannelUpdateParams{
      		Settings: anthropic.BetaClaudeTagSettingsUpdateParam{
      			Enabled: anthropic.Bool(false),
      		},
      	},
      )
      if err != nil {
      	log.Fatal(err)
      }

      fmt.Println(channel.Settings.Enabled)
      ```

      ```java Java
      import com.anthropic.models.beta.organization.claudetag.BetaClaudeTagSettingsUpdate;
      import com.anthropic.models.beta.organization.claudetag.slackchannels.SlackChannelUpdateParams;

      void main() {
          AnthropicClient client = AnthropicOkHttpClient.fromEnv();

          var params = SlackChannelUpdateParams.builder()
              .settings(BetaClaudeTagSettingsUpdate.builder()
                  .enabled(false)
                  .build())
              .build();
          var channel = client.beta().organization().claudeTag().slackChannels()
              .update("slch_011CZkZmRt4vNq8sHbYw2KdX", params);

          IO.println(channel.settings().enabled().orElse(null));
      }
      ```

      ```php PHP
      $client = new Client();

      $channel = $client->beta->organization->claudeTag->slackChannels->update(
          id: 'slch_011CZkZmRt4vNq8sHbYw2KdX',
          settings: ['enabled' => false],
      );

      echo json_encode($channel->settings->enabled) . "\n";
      ```

      ```ruby Ruby
      client = Anthropic::Client.new

      channel_id = "slch_011CZkZmRt4vNq8sHbYw2KdX"
      channel = client.beta.organization.claude_tag.slack_channels.update(
        channel_id,
        settings: { enabled: false }
      )

      puts channel.settings.enabled
      ```

      ```rust Rust
      let client = Client::from_env()?;

      let params = SlackChannelUpdateParams::builder()
          .id("slch_011CZkZmRt4vNq8sHbYw2KdX")
          .settings(BetaClaudeTagSettingsUpdate::new().enabled(false))
          .build();
      let channel = client
          .beta()
          .organization()
          .claude_tag()
          .slack_channels()
          .update(params)
          .await?;

      if let Some(enabled) = channel.settings.enabled {
          println!("{enabled}");
      }
      ```
    </CodeGroup>

    The response is the channel, with the settings that it stores but not the ones that it inherits.
  </Step>
</Steps>

If the API rejects one setting for a channel or workspace, it stores none of them. Find the fix in [Claude Tag API troubleshooting](https://platform.claude.com/docs/en/manage-claude/claude-tag-api/troubleshooting).

## Change a workspace’s settings

Change a workspace’s setting to apply it in every channel that doesn’t set its own. Instructions are the exception: a channel adds its own to the workspace’s.

<Warning>
  Changing a workspace’s [guest policy](https://platform.claude.com/docs/en/manage-claude/claude-tag-api/setting-values#guest-policy) can end Claude’s running sessions in the channels that inherit it.
</Warning>

Send the workspace’s `slws_` ID, which [List Slack Workspaces](https://platform.claude.com/docs/en/api/beta/organization/claude_tag/slack_workspaces/list) returns. This request sets the guest policy to `restrict`, so Claude doesn’t answer while a guest is in a channel:

<CodeGroup>
  ```bash cURL
  curl -X POST "https://api.anthropic.com/v1/organizations/claude_tag/slack_workspaces/slws_011CZkZnWa7xPc3uJfZe5LgT" \
    -H "content-type: application/json" \
    -H "x-api-key: $ANTHROPIC_API_KEY" \
    -H "anthropic-version: 2026-10-21" \
    -H "anthropic-beta: experimental-claude-tag-2026-10-21" \
    -d '{"settings": {"guest_policy": {"type": "restrict"}}}'
  ```

  ```bash CLI
  ant beta:organization:claude-tag:slack-workspaces update \
    --id slws_011CZkZnWa7xPc3uJfZe5LgT \
    --settings '{guest_policy: {type: restrict}}'
  ```

  ```python Python
  client = anthropic.Anthropic()

  workspace = client.beta.organization.claude_tag.slack_workspaces.update(
      "slws_011CZkZnWa7xPc3uJfZe5LgT",
      settings={"guest_policy": {"type": "restrict"}},
  )

  print(workspace.settings.guest_policy)
  ```

  ```typescript TypeScript
  const client = new Anthropic();

  const workspace = await client.beta.organization.claudeTag.slackWorkspaces.update(
    "slws_011CZkZnWa7xPc3uJfZe5LgT",
    { settings: { guest_policy: { type: "restrict" } } }
  );

  console.log(workspace.settings.guest_policy?.type);
  ```

  ```csharp C#
  using Anthropic.Models.Beta.Organization.ClaudeTag;

  AnthropicClient client = new();

  var workspace = await client.Beta.Organization.ClaudeTag.SlackWorkspaces.Update(
      "slws_011CZkZnWa7xPc3uJfZe5LgT",
      new() { Settings = new() { GuestPolicy = new BetaClaudeTagGuestPolicyRestrict() } }
  );

  Console.WriteLine(workspace.Settings.GuestPolicy?.Type.Raw());
  ```

  ```go Go
  client := anthropic.NewClient()

  workspace, err := client.Beta.Organization.ClaudeTag.SlackWorkspaces.Update(
  	context.Background(),
  	"slws_011CZkZnWa7xPc3uJfZe5LgT",
  	anthropic.BetaOrganizationClaudeTagSlackWorkspaceUpdateParams{
  		Settings: anthropic.BetaClaudeTagSettingsUpdateParam{
  			GuestPolicy: anthropic.BetaClaudeTagGuestPolicyUnionParam{
  				OfRestrict: &anthropic.BetaClaudeTagGuestPolicyRestrictParam{},
  			},
  		},
  	},
  )
  if err != nil {
  	log.Fatal(err)
  }

  fmt.Println(workspace.Settings.GuestPolicy.Type)
  ```

  ```java Java
  import com.anthropic.models.beta.organization.claudetag.BetaClaudeTagGuestPolicyRestrict;
  import com.anthropic.models.beta.organization.claudetag.BetaClaudeTagSettingsUpdate;
  import com.anthropic.models.beta.organization.claudetag.slackworkspaces.SlackWorkspaceUpdateParams;

  void main() {
      AnthropicClient client = AnthropicOkHttpClient.fromEnv();

      var params = SlackWorkspaceUpdateParams.builder()
          .settings(BetaClaudeTagSettingsUpdate.builder()
              .guestPolicy(BetaClaudeTagGuestPolicyRestrict.builder().build())
              .build())
          .build();
      var workspace = client.beta().organization().claudeTag().slackWorkspaces()
          .update("slws_011CZkZnWa7xPc3uJfZe5LgT", params);

      IO.println(workspace.settings().guestPolicy().map(policy -> policy.type().asString()).orElse(null));
  }
  ```

  ```php PHP
  $client = new Client();

  $workspace = $client->beta->organization->claudeTag->slackWorkspaces->update(
      id: 'slws_011CZkZnWa7xPc3uJfZe5LgT',
      settings: ['guestPolicy' => ['type' => 'restrict']],
  );

  echo "{$workspace->settings->guestPolicy?->type}\n";
  ```

  ```ruby Ruby
  client = Anthropic::Client.new

  workspace_id = "slws_011CZkZnWa7xPc3uJfZe5LgT"
  workspace = client.beta.organization.claude_tag.slack_workspaces.update(
    workspace_id,
    settings: { guest_policy: { type: :restrict } }
  )

  puts workspace.settings.guest_policy&.type
  ```

  ```rust Rust
  use anthropic::{
      Client,
      types::beta::organization::claude_tag::{
          BetaClaudeTagGuestPolicy, BetaClaudeTagSettingsUpdate,
          slack_workspaces::SlackWorkspaceUpdateParams,
      },
  };

  #[tokio::main]
  async fn main() -> anthropic::Result<()> {
      let client = Client::from_env()?;

      let settings =
          BetaClaudeTagSettingsUpdate::new().guest_policy(BetaClaudeTagGuestPolicy::restrict());
      let params = SlackWorkspaceUpdateParams::builder()
          .id("slws_011CZkZnWa7xPc3uJfZe5LgT")
          .settings(settings)
          .build();
      let workspace = client
          .beta()
          .organization()
          .claude_tag()
          .slack_workspaces()
          .update(params)
          .await?;

      if let Some(guest_policy) = &workspace.settings.guest_policy {
          println!("{guest_policy:?}");
      }
      Ok(())
  }
  ```
</CodeGroup>

## Clear a setting

To make a channel or workspace inherit a setting again, set it to `null`. A setting that you leave out keeps its value. Clearing a stored `false` can turn Claude on. Clearing a guest policy of `restrict` can let Claude answer while a Slack guest is in the channel.

This request clears a channel’s instructions:

<CodeGroup>
  ```bash cURL
  curl -X POST "https://api.anthropic.com/v1/organizations/claude_tag/slack_channels/slch_011CZkZmRt4vNq8sHbYw2KdX" \
    -H "content-type: application/json" \
    -H "x-api-key: $ANTHROPIC_API_KEY" \
    -H "anthropic-version: 2026-10-21" \
    -H "anthropic-beta: experimental-claude-tag-2026-10-21" \
    -d '{"settings": {"instructions": null}}'
  ```

  ```bash CLI
  ant beta:organization:claude-tag:slack-channels update \
    --id slch_011CZkZmRt4vNq8sHbYw2KdX \
    --settings '{instructions: null}'
  ```

  ```python Python
  client = anthropic.Anthropic()

  channel = client.beta.organization.claude_tag.slack_channels.update(
      "slch_011CZkZmRt4vNq8sHbYw2KdX",
      settings={"instructions": None},
  )

  print(channel.settings.instructions)
  ```

  ```typescript TypeScript
  const client = new Anthropic();

  const channel = await client.beta.organization.claudeTag.slackChannels.update(
    "slch_011CZkZmRt4vNq8sHbYw2KdX",
    { settings: { instructions: null } }
  );

  console.log(channel.settings.instructions);
  ```

  ```csharp C#
  AnthropicClient client = new();

  var channel = await client.Beta.Organization.ClaudeTag.SlackChannels.Update(
      "slch_011CZkZmRt4vNq8sHbYw2KdX",
      new() { Settings = new() { Instructions = null } }
  );

  Console.WriteLine(channel.Settings.Instructions);
  ```

  ```go Go
  import (
  	"context"
  	"fmt"
  	"log"

  	"github.com/anthropics/anthropic-sdk-go/v2"
  	"github.com/anthropics/anthropic-sdk-go/v2/packages/param"
  )

  func main() {
  	client := anthropic.NewClient()

  	channel, err := client.Beta.Organization.ClaudeTag.SlackChannels.Update(
  		context.Background(),
  		"slch_011CZkZmRt4vNq8sHbYw2KdX",
  		anthropic.BetaOrganizationClaudeTagSlackChannelUpdateParams{
  			Settings: anthropic.BetaClaudeTagSettingsUpdateParam{
  				Instructions: param.Null[string](),
  			},
  		},
  	)
  	if err != nil {
  		log.Fatal(err)
  	}

  	fmt.Println(channel.Settings.Instructions)
  }
  ```

  ```java Java
  import com.anthropic.models.beta.organization.claudetag.BetaClaudeTagSettingsUpdate;
  import com.anthropic.models.beta.organization.claudetag.slackchannels.SlackChannelUpdateParams;

  void main() {
      AnthropicClient client = AnthropicOkHttpClient.fromEnv();

      var params = SlackChannelUpdateParams.builder()
          .settings(BetaClaudeTagSettingsUpdate.builder()
              .instructions(Optional.empty())
              .build())
          .build();
      var channel = client.beta().organization().claudeTag().slackChannels()
          .update("slch_011CZkZmRt4vNq8sHbYw2KdX", params);

      IO.println(channel.settings().instructions().orElse(null));
  }
  ```

  ```php PHP
  use Anthropic\Beta\Organization\ClaudeTag\ClaudeTagSettingsUpdate;
  // ...

  $client = new Client();

  $channel = $client->beta->organization->claudeTag->slackChannels->update(
      id: 'slch_011CZkZmRt4vNq8sHbYw2KdX',
      settings: (new ClaudeTagSettingsUpdate())->withInstructions(null),
  );

  echo "{$channel->settings->instructions}\n";
  ```

  ```ruby Ruby
  client = Anthropic::Client.new

  channel_id = "slch_011CZkZmRt4vNq8sHbYw2KdX"
  channel = client.beta.organization.claude_tag.slack_channels.update(
    channel_id,
    settings: { instructions: nil }
  )

  puts channel.settings.instructions
  ```

  ```rust Rust
  let client = Client::from_env()?;

  let params = SlackChannelUpdateParams::builder()
      .id("slch_011CZkZmRt4vNq8sHbYw2KdX")
      .settings(BetaClaudeTagSettingsUpdate::new().instructions(Nullable::Null))
      .build();
  let channel = client
      .beta()
      .organization()
      .claude_tag()
      .slack_channels()
      .update(params)
      .await?;

  println!("{:?}", channel.settings.instructions);
  ```
</CodeGroup>

The response has no instructions, and only the inherited ones apply.

A request that clears either of these stored values returns `400`:

* The [reply mode](https://platform.claude.com/docs/en/manage-claude/claude-tag-api/setting-values#reply-mode), which sets how Claude takes part in a channel
* An environment that’s a [restricted runner pool](https://platform.claude.com/docs/en/manage-claude/claude-tag-api/setting-values#restricted-pools), which only some members may use and an organization owner chooses in claude.ai

## Turn Claude on only in approved channels

Any member can invite Claude to a public channel. To limit Claude to approved channels, turn it on in each of them and off by default.

### Turn Claude on in a channel

To turn Claude on in an approved channel, follow these steps:

1. [Set up the channel](https://platform.claude.com/docs/en/manage-claude/claude-tag-api#basic-usage) with `enabled` (csharp, go: `Enabled`) set to `true`. If it’s already set up, it keeps its other settings.
2. Right after that, [attach each Bundle](https://platform.claude.com/docs/en/manage-claude/claude-tag-api/bundles#attach) (a named set of access) that the channel needs, so its first session has its tools.

### Turn Claude off by default

<Warning>
  These steps turn Claude off in channels that are in use, so turn it on in your approved channels first.
</Warning>

These steps also turn Claude off in group direct messages. They might turn it off in an approved channel that’s shared across an Enterprise Grid.

To turn Claude off in all other channels, follow these steps once:

1. If [Claude Tag read-only mode](https://platform.claude.com/docs/en/manage-claude/claude-tag-api/read-only-mode) is on, ask an organization owner to turn it off.
2. Ask the owner to turn off the default, **Enable Claude Tag in Slack**, on the [**Slack** page of Claude Tag settings](https://claude.ai/admin-settings/claude-tag/channels/slack) in claude.ai.
3. To stop people from turning Claude on by hand, ask the owner to [turn on read-only mode](https://platform.claude.com/docs/en/manage-claude/claude-tag-api/read-only-mode#turn-on), which doesn’t block API requests.
4. [Audit every channel](https://platform.claude.com/docs/en/manage-claude/claude-tag-api/audit#audit-every-channel) and workspace. [Clear the setting](https://platform.claude.com/docs/en/manage-claude/claude-tag-api/settings#clear-a-setting) `enabled` (csharp, go: `Enabled`) on each workspace and unapproved channel that stores `true`.

A channel that Claude is invited to later inherits the default, so Claude stays off there.

These steps don’t cover one-to-one direct messages. To limit those or a Grid’s shared channels, see [Limit Claude Tag to specific channels](https://claude.com/docs/claude-tag/admins/restrict-access#limit-claude-tag-to-specific-channels) in the Claude Tag documentation.

## Sync settings from version control

<Warning>
  A sync can end running sessions or let Claude answer where it didn’t before.
</Warning>

Before you sync, check for these changes:

* Changing a guest policy can end running sessions.
* Clearing a stored `false` can turn Claude on.
* Clearing a guest policy of `restrict` can let Claude answer while a Slack guest is in the channel.

To make your channels match your configuration, follow these steps:

1. Key your configuration by Slack’s own IDs and [find each channel](https://platform.claude.com/docs/en/manage-claude/claude-tag-api/settings#change-a-channel) by them. Set up any that’s missing.
2. Compare each returned channel’s [stored values](https://platform.claude.com/docs/en/manage-claude/claude-tag-api/setting-values#stored-and-inherited) with your configuration.
3. Send the settings that differ, and clear the ones that your configuration doesn’t declare.

Step 3 has two exceptions:

* **Reply mode:** You can’t clear it, so leave it out unless your configuration declares one.
* **Restricted runner pool:** If the API refuses the environment with `runner_pool_restricted`, resend the other settings and report the difference to an organization owner.

To stop most manual changes between runs, ask an organization owner to [turn on read-only mode](https://platform.claude.com/docs/en/manage-claude/claude-tag-api/read-only-mode#turn-on).

## Reference

<CardGroup cols={2}>
  <Card title="Slack channel endpoints" icon="code-brackets" href="https://platform.claude.com/docs/en/api/beta/organization/claude_tag/slack_channels">
    Look up the requests for a channel
  </Card>

  <Card title="Slack workspace endpoints" icon="code-brackets" href="https://platform.claude.com/docs/en/api/beta/organization/claude_tag/slack_workspaces">
    Look up the requests for a workspace
  </Card>

  <Card title="Claude Tag setting values and inheritance" icon="sliders" href="https://platform.claude.com/docs/en/manage-claude/claude-tag-api/setting-values">
    Look up each setting’s values, limits, and inheritance rule
  </Card>

  <Card title="Claude Tag channel and workspace rules" icon="book" href="https://platform.claude.com/docs/en/manage-claude/claude-tag-api/channel-rules">
    Look up setup, removal, and Enterprise Grid rules
  </Card>
</CardGroup>