---
title: Claude Tag Bundles
url: https://platform.claude.com/docs/en/manage-claude/claude-tag-api/bundles
description: Find Bundles, attach them to Slack channels or workspaces, change their instructions, and detach them.
featureMetadata:
  status: beta
  betaHeader: experimental-claude-tag-2026-10-21
---

> **Beta:** The Claude Tag API is available to Claude Enterprise organizations only.

A Bundle is a named set of access, such as connectors, repositories, plugins, credentials, and domains, with optional instructions for Claude. Attach a Bundle to a Slack channel or workspace so that Claude can work with a team’s tools there.

## When to use Bundles

Use Bundles when you:

* Want Claude to have the same access in several channels or across a workspace
* Grant teams their tools from a pipeline
* Need to take back access that you gave a channel or workspace
* Need to update the instructions for a set of tools

To give instructions to one channel or workspace instead, [change Claude Tag settings](https://platform.claude.com/docs/en/manage-claude/claude-tag-api/settings). If you already use Terraform, [manage Claude Tag with Terraform](https://platform.claude.com/docs/en/manage-claude/claude-tag-api/terraform).

## How Bundles work

If you attach a Bundle named Support tools to your support channel, Claude can use it in that channel. If you attach it to the workspace, Claude can use it across the workspace, in public and private channels. Each attachment is called a Bundle target.

Organization owners and Claude Tag admins can [create a Bundle in claude.ai](https://claude.com/docs/claude-tag/admins/add-connections#create-a-bundle). They can delete one only there.

With the API, you attach or detach a Bundle. You can also change parts of it, including the following:

* [Instructions for Claude](https://platform.claude.com/docs/en/manage-claude/claude-tag-api/bundles#instructions)
* [GitHub repositories](https://platform.claude.com/docs/en/manage-claude/claude-tag-bundle-repositories)
* [Plugins that a Bundle loads](https://platform.claude.com/docs/en/manage-claude/claude-tag-bundle-plugins)
* [Credentials for outside services](https://platform.claude.com/docs/en/manage-claude/claude-tag-api/credentials)
* [Allowed and blocked domains](https://platform.claude.com/docs/en/manage-claude/claude-tag-api/domains)

## Before you begin

In addition to the [Claude Tag API prerequisites](https://platform.claude.com/docs/en/manage-claude/claude-tag-api#prerequisites), you need the following:

* **Scopes:** The Enterprise Admin API key in `ANTHROPIC_API_KEY` needs `read:claude_tag` to read and `write:claude_tag` to make changes.
* **A channel or workspace that’s set up:** Only [channels and workspaces that are set up](https://platform.claude.com/docs/en/manage-claude/claude-tag-api/channel-rules#set-up-and-ownership) have an ID in the API. Attaching never sets a channel up.

## Find a Bundle

List your organization’s Bundles to get a Bundle’s ID, which starts with `capp_`:

<CodeGroup>
  ```bash cURL
  curl "https://api.anthropic.com/v1/organizations/claude_tag/bundles" \
    -H "x-api-key: $ANTHROPIC_API_KEY" \
    -H "anthropic-version: 2026-10-21" \
    -H "anthropic-beta: experimental-claude-tag-2026-10-21"
  ```

  ```bash CLI
  ant beta:organization:claude-tag:bundles list
  ```

  ```python Python
  client = anthropic.Anthropic()

  bundles = client.beta.organization.claude_tag.bundles.list()

  # Automatically fetches more pages as needed.
  for bundle in bundles:
      print(f"{bundle.id}: {bundle.display_name}")
  ```

  ```typescript TypeScript
  const client = new Anthropic();

  const bundles = await client.beta.organization.claudeTag.bundles.list();

  for await (const bundle of bundles) {
    console.log(`${bundle.id}: ${bundle.display_name}`);
  }
  ```

  ```csharp C#
  AnthropicClient client = new();

  var page = await client.Beta.Organization.ClaudeTag.Bundles.List();

  await foreach (var bundle in page.Paginate())
  {
      Console.WriteLine($"{bundle.ID}: {bundle.DisplayName}");
  }
  ```

  ```go Go
  client := anthropic.NewClient()

  bundles := client.Beta.Organization.ClaudeTag.Bundles.ListAutoPaging(
  	context.Background(),
  	anthropic.BetaOrganizationClaudeTagBundleListParams{},
  )

  for bundles.Next() {
  	bundle := bundles.Current()
  	fmt.Printf("%s: %s\n", bundle.ID, bundle.DisplayName)
  }
  if err := bundles.Err(); err != nil {
  	log.Fatal(err)
  }
  ```

  ```java Java
  AnthropicClient client = AnthropicOkHttpClient.fromEnv();

  var bundles = client.beta().organization().claudeTag().bundles().list();

  for (var bundle : bundles.autoPager()) {
      IO.println(bundle.id() + ": " + bundle.displayName());
  }
  ```

  ```php PHP
  $client = new Client();

  $bundles = $client->beta->organization->claudeTag->bundles->list();

  // Automatically fetches more pages as needed.
  foreach ($bundles->pagingEachItem() as $bundle) {
      echo "{$bundle->id}: {$bundle->displayName}\n";
  }
  ```

  ```ruby Ruby
  client = Anthropic::Client.new

  page = client.beta.organization.claude_tag.bundles.list

  page.auto_paging_each do |bundle|
    puts "#{bundle.id}: #{bundle.display_name}"
  end
  ```

  ```rust Rust
  // cargo add anthropic --features admin
  let client = Client::from_env()?;

  let params = BundleListParams::new();
  let mut bundles = client
      .beta()
      .organization()
      .claude_tag()
      .bundles()
      .list(params)
      .auto_pager();

  // Automatically fetches more pages as needed.
  while let Some(bundle) = bundles.try_next().await? {
      println!("{}: {}", bundle.id, bundle.display_name);
  }
  ```
</CodeGroup>

The response is a [paginated list](https://platform.claude.com/docs/en/manage-claude/claude-tag-api/rules-and-limits#pagination), newest first:

```json Response
{
  "data": [
    {
      "type": "bundle",
      "id": "capp_011CZkZjLP1cWxj5EtMmdgbq",
      "display_name": "Support tools",
      "description": "Issue tracker and the support runbooks repository.",
      "instructions": "Check the support runbooks before you answer a customer question.",
      "created_at": "2026-09-12T08:15:30Z",
      "updated_at": "2026-09-30T13:02:47Z"
    }
  ],
  "next_page": null
}
```

To read one Bundle, send its ID:

<CodeGroup>
  ```bash cURL
  curl "https://api.anthropic.com/v1/organizations/claude_tag/bundles/capp_011CZkZjLP1cWxj5EtMmdgbq" \
    -H "x-api-key: $ANTHROPIC_API_KEY" \
    -H "anthropic-version: 2026-10-21" \
    -H "anthropic-beta: experimental-claude-tag-2026-10-21"
  ```

  ```bash CLI
  ant beta:organization:claude-tag:bundles retrieve \
    --bundle-id capp_011CZkZjLP1cWxj5EtMmdgbq
  ```

  ```python Python
  client = anthropic.Anthropic()

  bundle = client.beta.organization.claude_tag.bundles.retrieve(
      "capp_011CZkZjLP1cWxj5EtMmdgbq"
  )

  print(bundle.display_name)
  ```

  ```typescript TypeScript
  const client = new Anthropic();

  const bundle = await client.beta.organization.claudeTag.bundles.retrieve(
    "capp_011CZkZjLP1cWxj5EtMmdgbq"
  );

  console.log(bundle.display_name);
  ```

  ```csharp C#
  AnthropicClient client = new();

  var bundle = await client.Beta.Organization.ClaudeTag.Bundles.Retrieve(
      "capp_011CZkZjLP1cWxj5EtMmdgbq"
  );

  Console.WriteLine(bundle.DisplayName);
  ```

  ```go Go
  client := anthropic.NewClient()

  bundle, err := client.Beta.Organization.ClaudeTag.Bundles.Get(
  	context.Background(),
  	"capp_011CZkZjLP1cWxj5EtMmdgbq",
  	anthropic.BetaOrganizationClaudeTagBundleGetParams{},
  )
  if err != nil {
  	log.Fatal(err)
  }

  fmt.Println(bundle.DisplayName)
  ```

  ```java Java
  AnthropicClient client = AnthropicOkHttpClient.fromEnv();

  var bundle = client.beta().organization().claudeTag().bundles()
      .retrieve("capp_011CZkZjLP1cWxj5EtMmdgbq");

  IO.println(bundle.displayName());
  ```

  ```php PHP
  $client = new Client();

  $bundle = $client->beta->organization->claudeTag->bundles->retrieve(
      bundleID: 'capp_011CZkZjLP1cWxj5EtMmdgbq',
  );

  echo "{$bundle->displayName}\n";
  ```

  ```ruby Ruby
  client = Anthropic::Client.new

  bundle_id = "capp_011CZkZjLP1cWxj5EtMmdgbq"
  bundle = client.beta.organization.claude_tag.bundles.retrieve(bundle_id)

  puts bundle.display_name
  ```

  ```rust Rust
  let client = Client::from_env()?;

  let bundle = client
      .beta()
      .organization()
      .claude_tag()
      .bundles()
      .retrieve("capp_011CZkZjLP1cWxj5EtMmdgbq")
      .await?;

  println!("{}", bundle.display_name);
  ```
</CodeGroup>

## Attach a Bundle

A channel’s members can use its Bundles through Claude, so attach sensitive ones only to private channels.

To attach a Bundle to a channel, first [find the channel’s `slch_` ID](https://platform.claude.com/docs/en/manage-claude/claude-tag-api/settings#change-a-channel), which isn’t Slack’s own ID. Send it as a Slack channel target:

<CodeGroup>
  ```bash cURL
  curl -X POST "https://api.anthropic.com/v1/organizations/claude_tag/bundles/capp_011CZkZjLP1cWxj5EtMmdgbq/targets" \
    -H "content-type: application/json" \
    -H "x-api-key: $ANTHROPIC_API_KEY" \
    -H "anthropic-version: 2026-10-21" \
    -H "anthropic-beta: experimental-claude-tag-2026-10-21" \
    -d '{
      "type": "slack_channel",
      "slack_channel_id": "slch_011CZkZmRt4vNq8sHbYw2KdX"
    }'
  ```

  ```bash CLI
  ant beta:organization:claude-tag:bundles:targets create \
    --bundle-id capp_011CZkZjLP1cWxj5EtMmdgbq \
    --target '{type: slack_channel, slack_channel_id: slch_011CZkZmRt4vNq8sHbYw2KdX}'
  ```

  ```python Python
  client = anthropic.Anthropic()

  target = client.beta.organization.claude_tag.bundles.targets.create(
      "capp_011CZkZjLP1cWxj5EtMmdgbq",
      target={
          "type": "slack_channel",
          "slack_channel_id": "slch_011CZkZmRt4vNq8sHbYw2KdX",
      },
  )

  print(target.id)
  ```

  ```typescript TypeScript
  const client = new Anthropic();

  const target = await client.beta.organization.claudeTag.bundles.targets.create(
    "capp_011CZkZjLP1cWxj5EtMmdgbq",
    { target: { type: "slack_channel", slack_channel_id: "slch_011CZkZmRt4vNq8sHbYw2KdX" } }
  );

  console.log(target.id);
  ```

  ```csharp C#
  using Anthropic.Models.Beta.Organization.ClaudeTag.Bundles.Targets;

  AnthropicClient client = new();

  var target = await client.Beta.Organization.ClaudeTag.Bundles.Targets.Create(
      "capp_011CZkZjLP1cWxj5EtMmdgbq",
      new()
      {
          Target = new BetaClaudeTagSlackChannelBundleTargetCreate
          {
              SlackChannelID = "slch_011CZkZmRt4vNq8sHbYw2KdX",
          },
      }
  );

  Console.WriteLine(target.ID);
  ```

  ```go Go
  client := anthropic.NewClient()

  target, err := client.Beta.Organization.ClaudeTag.Bundles.Targets.New(
  	context.Background(),
  	"capp_011CZkZjLP1cWxj5EtMmdgbq",
  	anthropic.BetaOrganizationClaudeTagBundleTargetNewParams{
  		Target: anthropic.BetaClaudeTagBundleTargetCreateUnionParam{
  			OfSlackChannel: &anthropic.BetaClaudeTagSlackChannelBundleTargetCreateParam{
  				SlackChannelID: "slch_011CZkZmRt4vNq8sHbYw2KdX",
  			},
  		},
  	},
  )
  if err != nil {
  	log.Fatal(err)
  }

  fmt.Println(target.ID)
  ```

  ```java Java
  import com.anthropic.models.beta.organization.claudetag.bundles.targets.TargetCreateParams;

  void main() {
      AnthropicClient client = AnthropicOkHttpClient.fromEnv();

      var params = TargetCreateParams.builder()
          .slackChannelTarget("slch_011CZkZmRt4vNq8sHbYw2KdX")
          .build();
      var target = client.beta().organization().claudeTag().bundles().targets()
          .create("capp_011CZkZjLP1cWxj5EtMmdgbq", params);

      IO.println(target.id());
  }
  ```

  ```php PHP
  $client = new Client();

  $target = $client->beta->organization->claudeTag->bundles->targets->create(
      bundleID: 'capp_011CZkZjLP1cWxj5EtMmdgbq',
      target: [
          'type' => 'slack_channel',
          'slackChannelID' => 'slch_011CZkZmRt4vNq8sHbYw2KdX',
      ],
  );

  echo "{$target->id}\n";
  ```

  ```ruby Ruby
  client = Anthropic::Client.new

  bundle_id = "capp_011CZkZjLP1cWxj5EtMmdgbq"
  target = client.beta.organization.claude_tag.bundles.targets.create(
    bundle_id,
    target: {
      type: :slack_channel,
      slack_channel_id: "slch_011CZkZmRt4vNq8sHbYw2KdX"
    }
  )

  puts target.id
  ```

  ```rust Rust
  use anthropic::{
      Client,
      types::beta::organization::claude_tag::bundles::targets::{
          BetaClaudeTagBundleTargetCreate, TargetCreateParams,
      },
  };

  #[tokio::main]
  async fn main() -> anthropic::Result<()> {
      let client = Client::from_env()?;

      let channel = BetaClaudeTagBundleTargetCreate::slack_channel("slch_011CZkZmRt4vNq8sHbYw2KdX");
      let params = TargetCreateParams::builder()
          .bundle_id("capp_011CZkZjLP1cWxj5EtMmdgbq")
          .target(channel)
          .build();
      let target = client
          .beta()
          .organization()
          .claude_tag()
          .bundles()
          .targets()
          .create(params)
          .await?;

      if let Some(id) = target.id() {
          println!("{id}");
      }
      Ok(())
  }
  ```
</CodeGroup>

The response is the Bundle target. To detach the Bundle later, you need the target’s ID and the Bundle’s:

```json Response
{
  "type": "slack_channel",
  "id": "btgt_011CZkZpBv9yQd6wKhAr8MnU1CZkZwPd5fSj8tMxUr3ZcH",
  "slack_channel_id": "slch_011CZkZmRt4vNq8sHbYw2KdX",
  "created_at": "2026-10-19T16:21:44Z"
}
```

A Bundle attached to a workspace also reaches its channels, including public ones. To attach one there, get the workspace’s `slws_` ID from [List Slack Workspaces](https://platform.claude.com/docs/en/api/beta/organization/claude_tag/slack_workspaces/list). Send it as a Slack workspace target:

<CodeGroup>
  ```bash cURL
  curl -X POST "https://api.anthropic.com/v1/organizations/claude_tag/bundles/capp_011CZkZjLP1cWxj5EtMmdgbq/targets" \
    -H "content-type: application/json" \
    -H "x-api-key: $ANTHROPIC_API_KEY" \
    -H "anthropic-version: 2026-10-21" \
    -H "anthropic-beta: experimental-claude-tag-2026-10-21" \
    -d '{
      "type": "slack_workspace",
      "slack_workspace_id": "slws_011CZkZnWa7xPc3uJfZe5LgT"
    }'
  ```

  ```bash CLI
  ant beta:organization:claude-tag:bundles:targets create \
    --bundle-id capp_011CZkZjLP1cWxj5EtMmdgbq \
    --target '{type: slack_workspace, slack_workspace_id: slws_011CZkZnWa7xPc3uJfZe5LgT}'
  ```

  ```python Python
  client = anthropic.Anthropic()

  target = client.beta.organization.claude_tag.bundles.targets.create(
      "capp_011CZkZjLP1cWxj5EtMmdgbq",
      target={
          "type": "slack_workspace",
          "slack_workspace_id": "slws_011CZkZnWa7xPc3uJfZe5LgT",
      },
  )

  print(target.id)
  ```

  ```typescript TypeScript
  const client = new Anthropic();

  const target = await client.beta.organization.claudeTag.bundles.targets.create(
    "capp_011CZkZjLP1cWxj5EtMmdgbq",
    { target: { type: "slack_workspace", slack_workspace_id: "slws_011CZkZnWa7xPc3uJfZe5LgT" } }
  );

  console.log(target.id);
  ```

  ```csharp C#
  using Anthropic.Models.Beta.Organization.ClaudeTag.Bundles.Targets;

  AnthropicClient client = new();

  var target = await client.Beta.Organization.ClaudeTag.Bundles.Targets.Create(
      "capp_011CZkZjLP1cWxj5EtMmdgbq",
      new()
      {
          Target = new BetaClaudeTagSlackWorkspaceBundleTargetCreate
          {
              SlackWorkspaceID = "slws_011CZkZnWa7xPc3uJfZe5LgT",
          },
      }
  );

  Console.WriteLine(target.ID);
  ```

  ```go Go
  client := anthropic.NewClient()

  target, err := client.Beta.Organization.ClaudeTag.Bundles.Targets.New(
  	context.Background(),
  	"capp_011CZkZjLP1cWxj5EtMmdgbq",
  	anthropic.BetaOrganizationClaudeTagBundleTargetNewParams{
  		Target: anthropic.BetaClaudeTagBundleTargetCreateUnionParam{
  			OfSlackWorkspace: &anthropic.BetaClaudeTagSlackWorkspaceBundleTargetCreateParam{
  				SlackWorkspaceID: "slws_011CZkZnWa7xPc3uJfZe5LgT",
  			},
  		},
  	},
  )
  if err != nil {
  	log.Fatal(err)
  }

  fmt.Println(target.ID)
  ```

  ```java Java
  import com.anthropic.models.beta.organization.claudetag.bundles.targets.TargetCreateParams;

  void main() {
      AnthropicClient client = AnthropicOkHttpClient.fromEnv();

      var params = TargetCreateParams.builder()
          .slackWorkspaceTarget("slws_011CZkZnWa7xPc3uJfZe5LgT")
          .build();
      var target = client.beta().organization().claudeTag().bundles().targets()
          .create("capp_011CZkZjLP1cWxj5EtMmdgbq", params);

      IO.println(target.id());
  }
  ```

  ```php PHP
  $client = new Client();

  $target = $client->beta->organization->claudeTag->bundles->targets->create(
      bundleID: 'capp_011CZkZjLP1cWxj5EtMmdgbq',
      target: [
          'type' => 'slack_workspace',
          'slackWorkspaceID' => 'slws_011CZkZnWa7xPc3uJfZe5LgT',
      ],
  );

  echo "{$target->id}\n";
  ```

  ```ruby Ruby
  client = Anthropic::Client.new

  bundle_id = "capp_011CZkZjLP1cWxj5EtMmdgbq"
  target = client.beta.organization.claude_tag.bundles.targets.create(
    bundle_id,
    target: {
      type: :slack_workspace,
      slack_workspace_id: "slws_011CZkZnWa7xPc3uJfZe5LgT"
    }
  )

  puts target.id
  ```

  ```rust Rust
  use anthropic::{
      Client,
      types::beta::organization::claude_tag::bundles::targets::{
          BetaClaudeTagBundleTargetCreate, TargetCreateParams,
      },
  };

  #[tokio::main]
  async fn main() -> anthropic::Result<()> {
      let client = Client::from_env()?;

      let workspace =
          BetaClaudeTagBundleTargetCreate::slack_workspace("slws_011CZkZnWa7xPc3uJfZe5LgT");
      let params = TargetCreateParams::builder()
          .bundle_id("capp_011CZkZjLP1cWxj5EtMmdgbq")
          .target(workspace)
          .build();
      let target = client
          .beta()
          .organization()
          .claude_tag()
          .bundles()
          .targets()
          .create(params)
          .await?;

      if let Some(id) = target.id() {
          println!("{id}");
      }
      Ok(())
  }
  ```
</CodeGroup>

After either request, Claude Tag tells [running sessions](https://claude.com/docs/claude-tag/concepts/glossary#session) in the channel or workspace that their access changed.

[Attaching a Bundle again](https://platform.claude.com/docs/en/manage-claude/claude-tag-api/bundle-rules-and-limits#attachments) in the same place returns the existing Bundle target. If a request fails, find the fix in [Claude Tag API troubleshooting](https://platform.claude.com/docs/en/manage-claude/claude-tag-api/troubleshooting).

## Change a Bundle’s instructions

A Bundle’s instructions are separate from a channel’s or workspace’s own. Every place where the Bundle is attached shares the same text.

To replace the instructions, send text that follows the [rules for Bundle instructions](https://platform.claude.com/docs/en/manage-claude/claude-tag-api/bundle-rules-and-limits#instructions):

<CodeGroup>
  ```bash cURL
  curl -X POST "https://api.anthropic.com/v1/organizations/claude_tag/bundles/capp_011CZkZjLP1cWxj5EtMmdgbq" \
    -H "content-type: application/json" \
    -H "x-api-key: $ANTHROPIC_API_KEY" \
    -H "anthropic-version: 2026-10-21" \
    -H "anthropic-beta: experimental-claude-tag-2026-10-21" \
    -d '{"instructions": "Look for an open issue before you file one."}'
  ```

  ```bash CLI
  ant beta:organization:claude-tag:bundles update \
    --bundle-id capp_011CZkZjLP1cWxj5EtMmdgbq \
    --instructions "Look for an open issue before you file one."
  ```

  ```python Python
  client = anthropic.Anthropic()

  bundle = client.beta.organization.claude_tag.bundles.update(
      "capp_011CZkZjLP1cWxj5EtMmdgbq",
      instructions="Look for an open issue before you file one.",
  )

  print(bundle.instructions)
  ```

  ```typescript TypeScript
  const client = new Anthropic();

  const bundle = await client.beta.organization.claudeTag.bundles.update(
    "capp_011CZkZjLP1cWxj5EtMmdgbq",
    { instructions: "Look for an open issue before you file one." }
  );

  console.log(bundle.instructions);
  ```

  ```csharp C#
  AnthropicClient client = new();

  var bundle = await client.Beta.Organization.ClaudeTag.Bundles.Update(
      "capp_011CZkZjLP1cWxj5EtMmdgbq",
      new() { Instructions = "Look for an open issue before you file one." }
  );

  Console.WriteLine(bundle.Instructions);
  ```

  ```go Go
  client := anthropic.NewClient()

  bundle, err := client.Beta.Organization.ClaudeTag.Bundles.Update(
  	context.Background(),
  	"capp_011CZkZjLP1cWxj5EtMmdgbq",
  	anthropic.BetaOrganizationClaudeTagBundleUpdateParams{
  		Instructions: anthropic.String("Look for an open issue before you file one."),
  	},
  )
  if err != nil {
  	log.Fatal(err)
  }

  fmt.Println(bundle.Instructions)
  ```

  ```java Java
  import com.anthropic.models.beta.organization.claudetag.bundles.BundleUpdateParams;

  void main() {
      AnthropicClient client = AnthropicOkHttpClient.fromEnv();

      var params = BundleUpdateParams.builder()
          .instructions("Look for an open issue before you file one.")
          .build();
      var bundle = client.beta().organization().claudeTag().bundles()
          .update("capp_011CZkZjLP1cWxj5EtMmdgbq", params);

      IO.println(bundle.instructions().orElse(""));
  }
  ```

  ```php PHP
  $client = new Client();

  // To clear the instructions, pass an empty string. This method leaves out null, which changes nothing.
  $bundle = $client->beta->organization->claudeTag->bundles->update(
      bundleID: 'capp_011CZkZjLP1cWxj5EtMmdgbq',
      instructions: 'Look for an open issue before you file one.',
  );

  echo "{$bundle->instructions}\n";
  ```

  ```ruby Ruby
  client = Anthropic::Client.new

  bundle_id = "capp_011CZkZjLP1cWxj5EtMmdgbq"
  bundle = client.beta.organization.claude_tag.bundles.update(
    bundle_id,
    instructions: "Look for an open issue before you file one."
  )

  puts bundle.instructions
  ```

  ```rust Rust
  let client = Client::from_env()?;

  let params = BundleUpdateParams::new("capp_011CZkZjLP1cWxj5EtMmdgbq")
      .instructions("Look for an open issue before you file one.");
  let bundle = client
      .beta()
      .organization()
      .claude_tag()
      .bundles()
      .update(params)
      .await?;

  println!("{}", bundle.instructions.as_deref().unwrap_or("none"));
  ```
</CodeGroup>

Only sessions that start after the update get the new text.

To clear the instructions, send an empty string.

## Detach a Bundle

Detaching removes one attachment. Claude keeps the Bundle’s access through any other attachment, such as one on the channel’s workspace. Running sessions might also keep the Bundle’s plugins and instructions.

To check for other attachments and get the Bundle target’s ID, [see where a Bundle is attached](https://platform.claude.com/docs/en/manage-claude/claude-tag-api/audit#bundle-attachments). Send that ID with the Bundle’s ID:

<CodeGroup>
  ```bash cURL
  curl -X DELETE "https://api.anthropic.com/v1/organizations/claude_tag/bundles/capp_011CZkZjLP1cWxj5EtMmdgbq/targets/btgt_011CZkZpBv9yQd6wKhAr8MnU1CZkZwPd5fSj8tMxUr3ZcH" \
    -H "x-api-key: $ANTHROPIC_API_KEY" \
    -H "anthropic-version: 2026-10-21" \
    -H "anthropic-beta: experimental-claude-tag-2026-10-21"
  ```

  ```bash CLI
  ant beta:organization:claude-tag:bundles:targets delete \
    --bundle-id capp_011CZkZjLP1cWxj5EtMmdgbq \
    --target-id btgt_011CZkZpBv9yQd6wKhAr8MnU1CZkZwPd5fSj8tMxUr3ZcH
  ```

  ```python Python
  client = anthropic.Anthropic()

  deleted_target = client.beta.organization.claude_tag.bundles.targets.delete(
      "btgt_011CZkZpBv9yQd6wKhAr8MnU1CZkZwPd5fSj8tMxUr3ZcH",
      bundle_id="capp_011CZkZjLP1cWxj5EtMmdgbq",
  )

  print(deleted_target.bundle_target_id)
  ```

  ```typescript TypeScript
  const client = new Anthropic();

  const deletedTarget = await client.beta.organization.claudeTag.bundles.targets.delete(
    "btgt_011CZkZpBv9yQd6wKhAr8MnU1CZkZwPd5fSj8tMxUr3ZcH",
    { bundle_id: "capp_011CZkZjLP1cWxj5EtMmdgbq" }
  );

  console.log(deletedTarget.bundle_target_id);
  ```

  ```csharp C#
  AnthropicClient client = new();

  var deletedTarget = await client.Beta.Organization.ClaudeTag.Bundles.Targets.Delete(
      "btgt_011CZkZpBv9yQd6wKhAr8MnU1CZkZwPd5fSj8tMxUr3ZcH",
      new() { BundleID = "capp_011CZkZjLP1cWxj5EtMmdgbq" }
  );

  Console.WriteLine(deletedTarget.BundleTargetID);
  ```

  ```go Go
  client := anthropic.NewClient()

  deletedTarget, err := client.Beta.Organization.ClaudeTag.Bundles.Targets.Delete(
  	context.Background(),
  	"btgt_011CZkZpBv9yQd6wKhAr8MnU1CZkZwPd5fSj8tMxUr3ZcH",
  	anthropic.BetaOrganizationClaudeTagBundleTargetDeleteParams{
  		BundleID: "capp_011CZkZjLP1cWxj5EtMmdgbq",
  	},
  )
  if err != nil {
  	log.Fatal(err)
  }

  fmt.Println(deletedTarget.BundleTargetID)
  ```

  ```java Java
  import com.anthropic.models.beta.organization.claudetag.bundles.targets.TargetDeleteParams;

  void main() {
      AnthropicClient client = AnthropicOkHttpClient.fromEnv();

      var params = TargetDeleteParams.builder()
          .bundleId("capp_011CZkZjLP1cWxj5EtMmdgbq")
          .build();
      var deletedTarget = client.beta().organization().claudeTag().bundles().targets()
          .delete("btgt_011CZkZpBv9yQd6wKhAr8MnU1CZkZwPd5fSj8tMxUr3ZcH", params);

      IO.println(deletedTarget.bundleTargetId());
  }
  ```

  ```php PHP
  $client = new Client();

  $deletedTarget = $client->beta->organization->claudeTag->bundles->targets->delete(
      targetID: 'btgt_011CZkZpBv9yQd6wKhAr8MnU1CZkZwPd5fSj8tMxUr3ZcH',
      bundleID: 'capp_011CZkZjLP1cWxj5EtMmdgbq',
  );

  echo "{$deletedTarget->bundleTargetID}\n";
  ```

  ```ruby Ruby
  client = Anthropic::Client.new

  bundle_id = "capp_011CZkZjLP1cWxj5EtMmdgbq"
  target_id = "btgt_011CZkZpBv9yQd6wKhAr8MnU1CZkZwPd5fSj8tMxUr3ZcH"
  deleted_target = client.beta.organization.claude_tag.bundles.targets.delete(
    target_id,
    bundle_id: bundle_id
  )

  puts deleted_target.bundle_target_id
  ```

  ```rust Rust
  let client = Client::from_env()?;

  let params = TargetDeleteParams::builder()
      .bundle_id("capp_011CZkZjLP1cWxj5EtMmdgbq")
      .target_id("btgt_011CZkZpBv9yQd6wKhAr8MnU1CZkZwPd5fSj8tMxUr3ZcH")
      .build();
  let deleted_target = client
      .beta()
      .organization()
      .claude_tag()
      .bundles()
      .targets()
      .delete(params)
      .await?;

  if let Some(id) = &deleted_target.bundle_target_id {
      println!("{id}");
  }
  ```
</CodeGroup>

The response confirms that the Bundle target is deleted:

```json Response
{
  "type": "bundle_target_deleted",
  "bundle_target_id": "btgt_011CZkZpBv9yQd6wKhAr8MnU1CZkZwPd5fSj8tMxUr3ZcH",
  "id": "btgt_011CZkZpBv9yQd6wKhAr8MnU1CZkZwPd5fSj8tMxUr3ZcH"
}
```

Claude Tag tells running sessions in the channel or workspace that their access changed.

## Considerations

Plan for the following:

* **Shared channels differ:** Sharing a channel with another workspace [changes which Bundles apply there](https://claude.com/docs/claude-tag/admins/attach-to-scope#attach-to-a-channel).
* **You can’t read a Bundle’s secrets:** No endpoint returns a credential’s secret.
* **Some Bundles change only in claude.ai:** Edit the contents of [Bundles that the API can’t change](https://platform.claude.com/docs/en/manage-claude/claude-tag-api/bundle-rules-and-limits#claude-ai-only) there.
* **On-call attachments can’t change:** The API can’t attach or detach the Bundle of an [on-call setup](https://claude.com/docs/claude-tag/admins/setup-oncall). It also can’t change attachments where that setup manages the channel or workspace.

## Reference

<CardGroup cols={2}>
  <Card title="Bundle endpoints" icon="code-brackets" href="https://platform.claude.com/docs/en/api/beta/organization/claude_tag/bundles">
    List, get, update, attach, and detach Bundles
  </Card>

  <Card title="Claude Tag Bundle rules and limits" icon="stack" href="https://platform.claude.com/docs/en/manage-claude/claude-tag-api/bundle-rules-and-limits">
    Look up attachment rules, text rules, and Bundles that you can’t change
  </Card>

  <Card title="Claude Tag Activity Feed events" icon="clock" href="https://platform.claude.com/docs/en/manage-claude/claude-tag-api/activity-feed-events">
    Look up the events that a Bundle change records
  </Card>
</CardGroup>