---
title: Manage a Claude Tag Bundle's credentials
url: https://platform.claude.com/docs/en/manage-claude/claude-tag-api/credentials
description: Add, read, update, and delete the credentials that Claude uses to call outside services through a Bundle.
featureMetadata:
  status: beta
  betaHeader: experimental-claude-tag-2026-10-21
---

> **Beta:** The Claude Tag API is available to Claude Enterprise organizations only.

A [Claude Tag Bundle](https://platform.claude.com/docs/en/manage-claude/claude-tag-api/bundles) can hold credentials for outside services, such as your billing API, so that Claude can work with those services from Slack. With the Claude Tag API, your own systems add those credentials and rotate their secrets.

## When to use Bundle credentials

Use Bundle credentials when you:

* Want Claude to call a service that takes an API key, a password, or a private key
* Rotate secrets from a pipeline or a secrets manager
* Must audit which credentials a Bundle holds
* Need Claude to stop using a credential

If the service uses another method, such as an OAuth sign-in or client secret, [add a connector to the Bundle in claude.ai](https://claude.com/docs/claude-tag/admins/add-connections#create-a-bundle). If it needs no credential, [allow its host](https://platform.claude.com/docs/en/manage-claude/claude-tag-api/domains#allow) instead. For GitHub, [add repositories to the Bundle](https://platform.claude.com/docs/en/manage-claude/claude-tag-bundle-repositories).

## How Bundle credentials work

Suppose a Bundle that’s attached to your support channel has a credential for `billing.example.com`. Claude runs a command such as `curl` to call that host over HTTPS. Claude Tag allows the request and adds either the secret or an access token that it gets with the secret.

Claude Tag doesn’t give Claude the secret, and no response from this API holds it. Claude does read the service’s responses, so it sees the secret if the service repeats it.

## Before you begin

In addition to the [Claude Tag API prerequisites](https://platform.claude.com/docs/en/manage-claude/claude-tag-api#prerequisites), you need the following:

* **Scopes:** The Enterprise Admin API key in `ANTHROPIC_API_KEY` needs `read:claude_tag` to read and `write:claude_tag` to make changes.
* **A Bundle ID:** [Find a Bundle](https://platform.claude.com/docs/en/manage-claude/claude-tag-api/bundles#list-bundles) to get its `capp_` ID.
* **An attachment:** [Attach the Bundle](https://platform.claude.com/docs/en/manage-claude/claude-tag-api/bundles#attach) to each Slack channel or workspace where Claude should use its credentials.

## Add a credential

Choose the credential’s type by the secret that you have:

| What you have | Type |
| ----- | ----- |
| An API key or token to send in an HTTP header | [`bearer`](https://platform.claude.com/docs/en/manage-claude/claude-tag-api/credential-rules#bearer) |
| A username and password | [`basic`](https://platform.claude.com/docs/en/manage-claude/claude-tag-api/credential-rules#basic) |
| The key file of a Google Cloud service account | [`gcp_service_account_key`](https://platform.claude.com/docs/en/manage-claude/claude-tag-api/credential-rules#service-account-key) |
| A private key for the OAuth 2.0 JSON Web Token (JWT) bearer flow | [`oauth2_jwt_bearer`](https://platform.claude.com/docs/en/manage-claude/claude-tag-api/credential-rules#jwt-bearer) |

Send a name, the service’s hosts, and an `auth` (csharp, go: `Auth`) object with the secret. Claude can use the credential with every HTTP method. It covers every path unless you send [path prefixes](https://platform.claude.com/docs/en/manage-claude/claude-tag-api/credential-rules#hosts-and-paths).

<Warning>
  Anyone who can work with Claude where the Bundle is attached can have Claude use the credential. Give the secret only the access that Claude needs.
</Warning>

This request adds a `bearer` credential with the secret from the `BILLING_API_KEY` environment variable. Write the header’s whole value, including any scheme such as `Bearer`:

<CodeGroup>
  ```bash cURL
  curl -X POST "https://api.anthropic.com/v1/organizations/claude_tag/bundles/capp_011CZkZjLP1cWxj5EtMmdgbq/credentials" \
    -H "content-type: application/json" \
    -H "x-api-key: $ANTHROPIC_API_KEY" \
    -H "anthropic-version: 2026-10-21" \
    -H "anthropic-beta: experimental-claude-tag-2026-10-21" \
    -d @- <<EOF
  {
    "display_name": "Billing API",
    "allowed_hosts": ["billing.example.com"],
    "auth": {
      "type": "bearer",
      "headers": [
        {"name": "Authorization", "value": "Bearer $BILLING_API_KEY"}
      ]
    }
  }
  EOF
  ```

  ```bash CLI
  ant beta:organization:claude-tag:bundles:credentials create \
    --bundle-id capp_011CZkZjLP1cWxj5EtMmdgbq <<YAML
  display_name: Billing API
  allowed_hosts: [billing.example.com]
  auth:
    type: bearer
    headers:
      - name: Authorization
        value: "Bearer $BILLING_API_KEY"
  YAML
  ```

  ```python Python
  import os
  # ...

  client = anthropic.Anthropic()

  secret = os.environ["BILLING_API_KEY"]

  credential = client.beta.organization.claude_tag.bundles.credentials.create(
      "capp_011CZkZjLP1cWxj5EtMmdgbq",
      display_name="Billing API",
      allowed_hosts=["billing.example.com"],
      auth={
          "type": "bearer",
          "headers": [{"name": "Authorization", "value": f"Bearer {secret}"}],
      },
  )

  print(credential.id)
  ```

  ```typescript TypeScript
  const client = new Anthropic();

  const secret = process.env.BILLING_API_KEY;
  if (!secret) {
    throw new Error("BILLING_API_KEY is not set");
  }

  const credential = await client.beta.organization.claudeTag.bundles.credentials.create(
    "capp_011CZkZjLP1cWxj5EtMmdgbq",
    {
      display_name: "Billing API",
      allowed_hosts: ["billing.example.com"],
      auth: {
        type: "bearer",
        headers: [{ name: "Authorization", value: `Bearer ${secret}` }]
      }
    }
  );

  console.log(credential.id);
  ```

  ```csharp C#
  using Anthropic.Models.Beta.Organization.ClaudeTag.Bundles.Credentials;

  AnthropicClient client = new();

  var secret =
      Environment.GetEnvironmentVariable("BILLING_API_KEY")
      ?? throw new InvalidOperationException("Set BILLING_API_KEY.");

  var credential = await client.Beta.Organization.ClaudeTag.Bundles.Credentials.Create(
      "capp_011CZkZjLP1cWxj5EtMmdgbq",
      new()
      {
          DisplayName = "Billing API",
          AllowedHosts = ["billing.example.com"],
          Auth = new BetaClaudeTagBundleCredentialBearerAuthParam
          {
              Headers = [new() { Name = "Authorization", Value = $"Bearer {secret}" }],
          },
      }
  );

  Console.WriteLine(credential.ID);
  ```

  ```go Go
  client := anthropic.NewClient()

  billingKey, ok := os.LookupEnv("BILLING_API_KEY")
  if !ok {
  	log.Fatal("BILLING_API_KEY is not set")
  }

  credential, err := client.Beta.Organization.ClaudeTag.Bundles.Credentials.New(
  	context.Background(),
  	"capp_011CZkZjLP1cWxj5EtMmdgbq",
  	anthropic.BetaOrganizationClaudeTagBundleCredentialNewParams{
  		DisplayName:  "Billing API",
  		AllowedHosts: []string{"billing.example.com"},
  		Auth: anthropic.BetaClaudeTagBundleCredentialAuthParamUnion{
  			OfBearer: &anthropic.BetaClaudeTagBundleCredentialBearerAuthParam{
  				Headers: []anthropic.BetaClaudeTagBundleCredentialHeaderParam{
  					{Name: "Authorization", Value: "Bearer " + billingKey},
  				},
  			},
  		},
  	},
  )
  if err != nil {
  	log.Fatal(err)
  }

  fmt.Println(credential.ID)
  ```

  ```java Java
  import com.anthropic.models.beta.organization.claudetag.bundles.credentials.BetaClaudeTagBundleCredentialHeaderParam;
  import com.anthropic.models.beta.organization.claudetag.bundles.credentials.CredentialCreateParams;

  void main() {
      AnthropicClient client = AnthropicOkHttpClient.fromEnv();

      var billingApiKey = Objects.requireNonNull(System.getenv("BILLING_API_KEY"));
      var header = BetaClaudeTagBundleCredentialHeaderParam.builder()
          .name("Authorization")
          .value("Bearer " + billingApiKey)
          .build();
      var params = CredentialCreateParams.builder()
          .displayName("Billing API")
          .addAllowedHost("billing.example.com")
          .bearerAuth(List.of(header))
          .build();
      var credential = client.beta().organization().claudeTag().bundles().credentials()
          .create("capp_011CZkZjLP1cWxj5EtMmdgbq", params);

      IO.println(credential.id());
  }
  ```

  ```php PHP
  $client = new Client();

  $apiKey = getenv('BILLING_API_KEY')
      ?: throw new \RuntimeException('BILLING_API_KEY is not set');

  $credential = $client->beta->organization->claudeTag->bundles->credentials->create(
      bundleID: 'capp_011CZkZjLP1cWxj5EtMmdgbq',
      displayName: 'Billing API',
      allowedHosts: ['billing.example.com'],
      auth: [
          'type' => 'bearer',
          'headers' => [
              ['name' => 'Authorization', 'value' => "Bearer {$apiKey}"],
          ],
      ],
  );

  echo "{$credential->id}\n";
  ```

  ```ruby Ruby
  client = Anthropic::Client.new

  bundle_id = "capp_011CZkZjLP1cWxj5EtMmdgbq"
  credential = client.beta.organization.claude_tag.bundles.credentials.create(
    bundle_id,
    display_name: "Billing API",
    allowed_hosts: ["billing.example.com"],
    auth: {
      type: :bearer,
      headers: [
        { name: "Authorization", value: "Bearer #{ENV.fetch("BILLING_API_KEY")}" }
      ]
    }
  )

  puts credential.id
  ```

  ```rust Rust
  use anthropic::{
      Client,
      types::beta::organization::claude_tag::bundles::credentials::{
          BetaClaudeTagBundleCredentialAuthParam, BetaClaudeTagBundleCredentialHeaderParam,
          CredentialCreateParams,
      },
  };
  use anyhow::Context;

  #[tokio::main]
  async fn main() -> anyhow::Result<()> {
      // cargo add anthropic --features admin
      let client = Client::from_env()?;

      let api_key = std::env::var("BILLING_API_KEY").context("BILLING_API_KEY is not set")?;
      let header = BetaClaudeTagBundleCredentialHeaderParam::builder()
          .name("Authorization")
          .value(format!("Bearer {api_key}"))
          .build();
      let params = CredentialCreateParams::builder()
          .bundle_id("capp_011CZkZjLP1cWxj5EtMmdgbq")
          .display_name("Billing API")
          .allowed_hosts(["billing.example.com"])
          .auth(BetaClaudeTagBundleCredentialAuthParam::bearer([header]))
          .build();
      let credential = client
          .beta()
          .organization()
          .claude_tag()
          .bundles()
          .credentials()
          .create(params)
          .await?;

      println!("{}", credential.id);
      Ok(())
  }
  ```
</CodeGroup>

The response is the credential without the secret. Later requests need its ID:

```json Response
{
  "type": "bundle_credential",
  "id": "apc_01SvpyRQK3nN6eH9uhRA7n1q",
  "bundle_id": "capp_011CZkZjLP1cWxj5EtMmdgbq",
  "display_name": "Billing API",
  "allowed_hosts": ["billing.example.com"],
  "path_prefixes": [],
  "auth": {
    "type": "bearer",
    "headers": [{ "name": "Authorization" }]
  },
  "read_only": false,
  "last_used_at": null,
  "created_at": "2026-12-10T09:30:12Z",
  "updated_at": "2026-12-10T09:30:12Z"
}
```

The API doesn’t try the secret against the service. To test it, wait about a minute and then ask Claude to use the service in a channel where the Bundle is attached.

If the API returns an error, see [Claude Tag API troubleshooting](https://platform.claude.com/docs/en/manage-claude/claude-tag-api/troubleshooting#credential-errors).

## Read a Bundle’s credentials

List a Bundle’s credentials to audit them or to find an ID:

<CodeGroup>
  ```bash cURL
  curl "https://api.anthropic.com/v1/organizations/claude_tag/bundles/capp_011CZkZjLP1cWxj5EtMmdgbq/credentials" \
    -H "x-api-key: $ANTHROPIC_API_KEY" \
    -H "anthropic-version: 2026-10-21" \
    -H "anthropic-beta: experimental-claude-tag-2026-10-21"
  ```

  ```bash CLI
  ant beta:organization:claude-tag:bundles:credentials list \
    --bundle-id capp_011CZkZjLP1cWxj5EtMmdgbq
  ```

  ```python Python
  client = anthropic.Anthropic()

  credentials = client.beta.organization.claude_tag.bundles.credentials.list(
      "capp_011CZkZjLP1cWxj5EtMmdgbq"
  )

  # Automatically fetches more pages as needed.
  for credential in credentials:
      print(credential.id, credential.display_name)
  ```

  ```typescript TypeScript
  const client = new Anthropic();

  const credentials = await client.beta.organization.claudeTag.bundles.credentials.list(
    "capp_011CZkZjLP1cWxj5EtMmdgbq"
  );

  for await (const credential of credentials) {
    console.log(credential.id, credential.display_name);
  }
  ```

  ```csharp C#
  AnthropicClient client = new();

  var page = await client.Beta.Organization.ClaudeTag.Bundles.Credentials.List(
      "capp_011CZkZjLP1cWxj5EtMmdgbq"
  );

  await foreach (var credential in page.Paginate())
  {
      Console.WriteLine($"{credential.ID} {credential.DisplayName}");
  }
  ```

  ```go Go
  client := anthropic.NewClient()

  credentials := client.Beta.Organization.ClaudeTag.Bundles.Credentials.ListAutoPaging(
  	context.Background(),
  	"capp_011CZkZjLP1cWxj5EtMmdgbq",
  	anthropic.BetaOrganizationClaudeTagBundleCredentialListParams{},
  )

  for credentials.Next() {
  	credential := credentials.Current()
  	fmt.Println(credential.ID, credential.DisplayName)
  }
  if err := credentials.Err(); err != nil {
  	log.Fatal(err)
  }
  ```

  ```java Java
  AnthropicClient client = AnthropicOkHttpClient.fromEnv();

  var credentials = client.beta().organization().claudeTag().bundles().credentials()
      .list("capp_011CZkZjLP1cWxj5EtMmdgbq");

  for (var credential : credentials.autoPager()) {
      IO.println(credential.id() + " " + credential.displayName());
  }
  ```

  ```php PHP
  $client = new Client();

  $credentials = $client->beta->organization->claudeTag->bundles->credentials->list(
      bundleID: 'capp_011CZkZjLP1cWxj5EtMmdgbq',
  );

  // Automatically fetches more pages as needed.
  foreach ($credentials->pagingEachItem() as $credential) {
      echo "{$credential->id} {$credential->displayName}\n";
  }
  ```

  ```ruby Ruby
  client = Anthropic::Client.new

  bundle_id = "capp_011CZkZjLP1cWxj5EtMmdgbq"
  page = client.beta.organization.claude_tag.bundles.credentials.list(bundle_id)

  page.auto_paging_each do |credential|
    puts "#{credential.id} #{credential.display_name}"
  end
  ```

  ```rust Rust
  let client = Client::from_env()?;

  let params = CredentialListParams::new("capp_011CZkZjLP1cWxj5EtMmdgbq");
  let mut credentials = client
      .beta()
      .organization()
      .claude_tag()
      .bundles()
      .credentials()
      .list(params)
      .auto_pager();

  // Automatically fetches more pages as needed.
  while let Some(credential) = credentials.try_next().await? {
      println!("{} {}", credential.id, credential.display_name);
  }
  ```
</CodeGroup>

The response is a [paginated list](https://platform.claude.com/docs/en/manage-claude/claude-tag-api/rules-and-limits#pagination), newest first. It includes credentials that people added outside this API, such as in claude.ai.

The API can’t update or delete [read-only credentials](https://platform.claude.com/docs/en/manage-claude/claude-tag-api/credential-rules#read-only), such as ones of a type that it can’t add. Their `read_only` (java, php: `readOnly`; csharp, go: `ReadOnly`) is `true`.

To read one credential, send its ID:

<CodeGroup>
  ```bash cURL
  curl "https://api.anthropic.com/v1/organizations/claude_tag/bundles/capp_011CZkZjLP1cWxj5EtMmdgbq/credentials/apc_01SvpyRQK3nN6eH9uhRA7n1q" \
    -H "x-api-key: $ANTHROPIC_API_KEY" \
    -H "anthropic-version: 2026-10-21" \
    -H "anthropic-beta: experimental-claude-tag-2026-10-21"
  ```

  ```bash CLI
  ant beta:organization:claude-tag:bundles:credentials retrieve \
    --bundle-id capp_011CZkZjLP1cWxj5EtMmdgbq \
    --credential-id apc_01SvpyRQK3nN6eH9uhRA7n1q
  ```

  ```python Python
  client = anthropic.Anthropic()

  credential = client.beta.organization.claude_tag.bundles.credentials.retrieve(
      "apc_01SvpyRQK3nN6eH9uhRA7n1q",
      bundle_id="capp_011CZkZjLP1cWxj5EtMmdgbq",
  )

  print(credential.display_name)
  ```

  ```typescript TypeScript
  const client = new Anthropic();

  const credential = await client.beta.organization.claudeTag.bundles.credentials.retrieve(
    "apc_01SvpyRQK3nN6eH9uhRA7n1q",
    { bundle_id: "capp_011CZkZjLP1cWxj5EtMmdgbq" }
  );

  console.log(credential.display_name);
  ```

  ```csharp C#
  AnthropicClient client = new();

  var credential = await client.Beta.Organization.ClaudeTag.Bundles.Credentials.Retrieve(
      "apc_01SvpyRQK3nN6eH9uhRA7n1q",
      new() { BundleID = "capp_011CZkZjLP1cWxj5EtMmdgbq" }
  );

  Console.WriteLine(credential.DisplayName);
  ```

  ```go Go
  client := anthropic.NewClient()

  credential, err := client.Beta.Organization.ClaudeTag.Bundles.Credentials.Get(
  	context.Background(),
  	"apc_01SvpyRQK3nN6eH9uhRA7n1q",
  	anthropic.BetaOrganizationClaudeTagBundleCredentialGetParams{
  		BundleID: "capp_011CZkZjLP1cWxj5EtMmdgbq",
  	},
  )
  if err != nil {
  	log.Fatal(err)
  }

  fmt.Println(credential.DisplayName)
  ```

  ```java Java
  import com.anthropic.models.beta.organization.claudetag.bundles.credentials.CredentialRetrieveParams;

  void main() {
      AnthropicClient client = AnthropicOkHttpClient.fromEnv();

      var params = CredentialRetrieveParams.builder()
          .bundleId("capp_011CZkZjLP1cWxj5EtMmdgbq")
          .build();
      var credential = client.beta().organization().claudeTag().bundles().credentials()
          .retrieve("apc_01SvpyRQK3nN6eH9uhRA7n1q", params);

      IO.println(credential.displayName());
  }
  ```

  ```php PHP
  $client = new Client();

  $credential = $client->beta->organization->claudeTag->bundles->credentials->retrieve(
      credentialID: 'apc_01SvpyRQK3nN6eH9uhRA7n1q',
      bundleID: 'capp_011CZkZjLP1cWxj5EtMmdgbq',
  );

  echo "{$credential->displayName}\n";
  ```

  ```ruby Ruby
  client = Anthropic::Client.new

  bundle_id = "capp_011CZkZjLP1cWxj5EtMmdgbq"
  credential_id = "apc_01SvpyRQK3nN6eH9uhRA7n1q"
  credential = client.beta.organization.claude_tag.bundles.credentials.retrieve(
    credential_id,
    bundle_id: bundle_id
  )

  puts credential.display_name
  ```

  ```rust Rust
  let client = Client::from_env()?;

  let params = CredentialRetrieveParams::builder()
      .bundle_id("capp_011CZkZjLP1cWxj5EtMmdgbq")
      .credential_id("apc_01SvpyRQK3nN6eH9uhRA7n1q")
      .build();
  let credential = client
      .beta()
      .organization()
      .claude_tag()
      .bundles()
      .credentials()
      .retrieve(params)
      .await?;

  println!("{}", credential.display_name);
  ```
</CodeGroup>

## Update a credential

Update a credential to rotate its secret or to change its name, hosts, or paths. Fields that you leave out keep their values, and each list that you send replaces the stored list. Some [credential updates](https://platform.claude.com/docs/en/manage-claude/claude-tag-api/credential-rules#updates), such as adding a host, must also send the secret.

<Warning>
  Before you rotate, read the credential and check its hosts and settings, including any [token endpoint](https://platform.claude.com/docs/en/manage-claude/claude-tag-api/credential-rules#jwt-bearer). They apply to the new secret, and someone else might have changed them.
</Warning>

This request rotates a `bearer` secret. Send every header that the credential needs:

<CodeGroup>
  ```bash cURL
  curl -X POST "https://api.anthropic.com/v1/organizations/claude_tag/bundles/capp_011CZkZjLP1cWxj5EtMmdgbq/credentials/apc_01SvpyRQK3nN6eH9uhRA7n1q" \
    -H "content-type: application/json" \
    -H "x-api-key: $ANTHROPIC_API_KEY" \
    -H "anthropic-version: 2026-10-21" \
    -H "anthropic-beta: experimental-claude-tag-2026-10-21" \
    -d @- <<EOF
  {
    "auth": {
      "type": "bearer",
      "headers": [
        {"name": "Authorization", "value": "Bearer $NEW_BILLING_API_KEY"}
      ]
    }
  }
  EOF
  ```

  ```bash CLI
  ant beta:organization:claude-tag:bundles:credentials update \
    --bundle-id capp_011CZkZjLP1cWxj5EtMmdgbq \
    --credential-id apc_01SvpyRQK3nN6eH9uhRA7n1q <<YAML
  auth:
    type: bearer
    headers:
      - name: Authorization
        value: "Bearer $NEW_BILLING_API_KEY"
  YAML
  ```

  ```python Python
  import os
  # ...

  client = anthropic.Anthropic()

  secret = os.environ["NEW_BILLING_API_KEY"]

  credential = client.beta.organization.claude_tag.bundles.credentials.update(
      "apc_01SvpyRQK3nN6eH9uhRA7n1q",
      bundle_id="capp_011CZkZjLP1cWxj5EtMmdgbq",
      auth={
          "type": "bearer",
          "headers": [{"name": "Authorization", "value": f"Bearer {secret}"}],
      },
  )

  print(credential.id)
  ```

  ```typescript TypeScript
  const client = new Anthropic();

  const secret = process.env.NEW_BILLING_API_KEY;
  if (!secret) {
    throw new Error("NEW_BILLING_API_KEY is not set");
  }

  const credential = await client.beta.organization.claudeTag.bundles.credentials.update(
    "apc_01SvpyRQK3nN6eH9uhRA7n1q",
    {
      bundle_id: "capp_011CZkZjLP1cWxj5EtMmdgbq",
      auth: {
        type: "bearer",
        headers: [{ name: "Authorization", value: `Bearer ${secret}` }]
      }
    }
  );

  console.log(credential.id);
  ```

  ```csharp C#
  using Anthropic.Models.Beta.Organization.ClaudeTag.Bundles.Credentials;

  AnthropicClient client = new();

  var secret =
      Environment.GetEnvironmentVariable("NEW_BILLING_API_KEY")
      ?? throw new InvalidOperationException("Set NEW_BILLING_API_KEY.");

  var credential = await client.Beta.Organization.ClaudeTag.Bundles.Credentials.Update(
      "apc_01SvpyRQK3nN6eH9uhRA7n1q",
      new()
      {
          BundleID = "capp_011CZkZjLP1cWxj5EtMmdgbq",
          Auth = new BetaClaudeTagBundleCredentialBearerAuthParam
          {
              Headers = [new() { Name = "Authorization", Value = $"Bearer {secret}" }],
          },
      }
  );

  Console.WriteLine(credential.ID);
  ```

  ```go Go
  client := anthropic.NewClient()

  billingKey, ok := os.LookupEnv("NEW_BILLING_API_KEY")
  if !ok {
  	log.Fatal("NEW_BILLING_API_KEY is not set")
  }

  credential, err := client.Beta.Organization.ClaudeTag.Bundles.Credentials.Update(
  	context.Background(),
  	"apc_01SvpyRQK3nN6eH9uhRA7n1q",
  	anthropic.BetaOrganizationClaudeTagBundleCredentialUpdateParams{
  		BundleID: "capp_011CZkZjLP1cWxj5EtMmdgbq",
  		Auth: anthropic.BetaClaudeTagBundleCredentialAuthUpdateUnionParam{
  			OfBearer: &anthropic.BetaClaudeTagBundleCredentialBearerAuthParam{
  				Headers: []anthropic.BetaClaudeTagBundleCredentialHeaderParam{
  					{Name: "Authorization", Value: "Bearer " + billingKey},
  				},
  			},
  		},
  	},
  )
  if err != nil {
  	log.Fatal(err)
  }

  fmt.Println(credential.ID)
  ```

  ```java Java
  import com.anthropic.models.beta.organization.claudetag.bundles.credentials.BetaClaudeTagBundleCredentialHeaderParam;
  import com.anthropic.models.beta.organization.claudetag.bundles.credentials.CredentialUpdateParams;

  void main() {
      AnthropicClient client = AnthropicOkHttpClient.fromEnv();

      var billingApiKey = Objects.requireNonNull(System.getenv("NEW_BILLING_API_KEY"));
      var header = BetaClaudeTagBundleCredentialHeaderParam.builder()
          .name("Authorization")
          .value("Bearer " + billingApiKey)
          .build();
      var params = CredentialUpdateParams.builder()
          .bundleId("capp_011CZkZjLP1cWxj5EtMmdgbq")
          .bearerAuth(List.of(header))
          .build();
      var credential = client.beta().organization().claudeTag().bundles().credentials()
          .update("apc_01SvpyRQK3nN6eH9uhRA7n1q", params);

      IO.println(credential.id());
  }
  ```

  ```php PHP
  $client = new Client();

  $apiKey = getenv('NEW_BILLING_API_KEY')
      ?: throw new \RuntimeException('NEW_BILLING_API_KEY is not set');

  $credential = $client->beta->organization->claudeTag->bundles->credentials->update(
      credentialID: 'apc_01SvpyRQK3nN6eH9uhRA7n1q',
      bundleID: 'capp_011CZkZjLP1cWxj5EtMmdgbq',
      auth: [
          'type' => 'bearer',
          'headers' => [
              ['name' => 'Authorization', 'value' => "Bearer {$apiKey}"],
          ],
      ],
  );

  echo "{$credential->id}\n";
  ```

  ```ruby Ruby
  client = Anthropic::Client.new

  bundle_id = "capp_011CZkZjLP1cWxj5EtMmdgbq"
  credential_id = "apc_01SvpyRQK3nN6eH9uhRA7n1q"
  credential = client.beta.organization.claude_tag.bundles.credentials.update(
    credential_id,
    bundle_id: bundle_id,
    auth: {
      type: :bearer,
      headers: [
        { name: "Authorization", value: "Bearer #{ENV.fetch("NEW_BILLING_API_KEY")}" }
      ]
    }
  )

  puts credential.id
  ```

  ```rust Rust
  use anthropic::{
      Client,
      types::beta::organization::claude_tag::bundles::credentials::{
          BetaClaudeTagBundleCredentialAuthUpdate, BetaClaudeTagBundleCredentialHeaderParam,
          CredentialUpdateParams,
      },
  };
  use anyhow::Context;

  #[tokio::main]
  async fn main() -> anyhow::Result<()> {
      let client = Client::from_env()?;

      let api_key = std::env::var("NEW_BILLING_API_KEY").context("NEW_BILLING_API_KEY is not set")?;
      let header = BetaClaudeTagBundleCredentialHeaderParam::builder()
          .name("Authorization")
          .value(format!("Bearer {api_key}"))
          .build();
      let params = CredentialUpdateParams::builder()
          .bundle_id("capp_011CZkZjLP1cWxj5EtMmdgbq")
          .credential_id("apc_01SvpyRQK3nN6eH9uhRA7n1q")
          .auth(BetaClaudeTagBundleCredentialAuthUpdate::bearer([header]))
          .build();
      let credential = client
          .beta()
          .organization()
          .claude_tag()
          .bundles()
          .credentials()
          .update(params)
          .await?;

      println!("{}", credential.id);
      Ok(())
  }
  ```
</CodeGroup>

An API update keeps the credential’s ID. Claude Tag starts using the new secret within about a minute, including in work that’s in progress. Wait a few minutes before you revoke the old secret at the service.

## Delete a credential

Deleting a credential ends the access that it gave Claude within about a minute. The secret still works at the service, so if it leaked, revoke it there too.

<Warning>
  You can’t undo deleting a credential. To add it again, you need your own copy of the secret.
</Warning>

Delete a read-only credential in claude.ai. For any other, send its ID:

<CodeGroup>
  ```bash cURL
  curl -X DELETE "https://api.anthropic.com/v1/organizations/claude_tag/bundles/capp_011CZkZjLP1cWxj5EtMmdgbq/credentials/apc_01SvpyRQK3nN6eH9uhRA7n1q" \
    -H "x-api-key: $ANTHROPIC_API_KEY" \
    -H "anthropic-version: 2026-10-21" \
    -H "anthropic-beta: experimental-claude-tag-2026-10-21"
  ```

  ```bash CLI
  ant beta:organization:claude-tag:bundles:credentials delete \
    --bundle-id capp_011CZkZjLP1cWxj5EtMmdgbq \
    --credential-id apc_01SvpyRQK3nN6eH9uhRA7n1q
  ```

  ```python Python
  client = anthropic.Anthropic()

  deleted = client.beta.organization.claude_tag.bundles.credentials.delete(
      "apc_01SvpyRQK3nN6eH9uhRA7n1q",
      bundle_id="capp_011CZkZjLP1cWxj5EtMmdgbq",
  )

  print(deleted.bundle_credential_id)
  ```

  ```typescript TypeScript
  const client = new Anthropic();

  const deleted = await client.beta.organization.claudeTag.bundles.credentials.delete(
    "apc_01SvpyRQK3nN6eH9uhRA7n1q",
    { bundle_id: "capp_011CZkZjLP1cWxj5EtMmdgbq" }
  );

  console.log(deleted.bundle_credential_id);
  ```

  ```csharp C#
  AnthropicClient client = new();

  var deleted = await client.Beta.Organization.ClaudeTag.Bundles.Credentials.Delete(
      "apc_01SvpyRQK3nN6eH9uhRA7n1q",
      new() { BundleID = "capp_011CZkZjLP1cWxj5EtMmdgbq" }
  );

  Console.WriteLine(deleted.BundleCredentialID);
  ```

  ```go Go
  client := anthropic.NewClient()

  deleted, err := client.Beta.Organization.ClaudeTag.Bundles.Credentials.Delete(
  	context.Background(),
  	"apc_01SvpyRQK3nN6eH9uhRA7n1q",
  	anthropic.BetaOrganizationClaudeTagBundleCredentialDeleteParams{
  		BundleID: "capp_011CZkZjLP1cWxj5EtMmdgbq",
  	},
  )
  if err != nil {
  	log.Fatal(err)
  }

  fmt.Println(deleted.BundleCredentialID)
  ```

  ```java Java
  import com.anthropic.models.beta.organization.claudetag.bundles.credentials.CredentialDeleteParams;

  void main() {
      AnthropicClient client = AnthropicOkHttpClient.fromEnv();

      var params = CredentialDeleteParams.builder()
          .bundleId("capp_011CZkZjLP1cWxj5EtMmdgbq")
          .build();
      var deleted = client.beta().organization().claudeTag().bundles().credentials()
          .delete("apc_01SvpyRQK3nN6eH9uhRA7n1q", params);

      IO.println(deleted.bundleCredentialId());
  }
  ```

  ```php PHP
  $client = new Client();

  $deleted = $client->beta->organization->claudeTag->bundles->credentials->delete(
      credentialID: 'apc_01SvpyRQK3nN6eH9uhRA7n1q',
      bundleID: 'capp_011CZkZjLP1cWxj5EtMmdgbq',
  );

  echo "{$deleted->bundleCredentialID}\n";
  ```

  ```ruby Ruby
  client = Anthropic::Client.new

  bundle_id = "capp_011CZkZjLP1cWxj5EtMmdgbq"
  credential_id = "apc_01SvpyRQK3nN6eH9uhRA7n1q"
  deleted = client.beta.organization.claude_tag.bundles.credentials.delete(
    credential_id,
    bundle_id: bundle_id
  )

  puts deleted.bundle_credential_id
  ```

  ```rust Rust
  let client = Client::from_env()?;

  let params = CredentialDeleteParams::builder()
      .bundle_id("capp_011CZkZjLP1cWxj5EtMmdgbq")
      .credential_id("apc_01SvpyRQK3nN6eH9uhRA7n1q")
      .build();
  let deleted = client
      .beta()
      .organization()
      .claude_tag()
      .bundles()
      .credentials()
      .delete(params)
      .await?;

  println!("{}", deleted.bundle_credential_id);
  ```
</CodeGroup>

The response holds the deleted credential’s ID in `bundle_credential_id` (java: `bundleCredentialId`; php: `bundleCredentialID`; csharp, go: `BundleCredentialID`).

## Considerations

Plan for the following:

* **The API can change credentials that people added:** Any key with the `write:claude_tag` scope can update or delete them unless they’re read-only, so limit who holds one.
* **A credential’s ID can change:** When a person replaces a secret in claude.ai, the credential gets a new ID, and the old one returns `404`. List the credentials to find the new one.
* **Some organizations can’t add or update credentials:** [Organizations with restricted changes](https://platform.claude.com/docs/en/manage-claude/claude-tag-api/bundle-rules-and-limits#restricted-organizations) include ones that store data outside the US.
* **Some Bundles change only in claude.ai:** [Bundles that the API can’t change](https://platform.claude.com/docs/en/manage-claude/claude-tag-api/bundle-rules-and-limits#claude-ai-only) include the one that an [on-call setup](https://claude.com/docs/claude-tag/admins/setup-oncall) attaches.

## Reference

<CardGroup cols={2}>
  <Card title="Claude Tag credential fields and rules" icon="list" href="https://platform.claude.com/docs/en/manage-claude/claude-tag-api/credential-rules">
    Look up endpoints, fields, credential types, and limits
  </Card>

  <Card title="Claude Tag Activity Feed events" icon="clock" href="https://platform.claude.com/docs/en/manage-claude/claude-tag-api/activity-feed-events">
    Look up the events that a credential change records
  </Card>
</CardGroup>