---
title: Manage a Claude Tag Bundle's domains
url: https://platform.claude.com/docs/en/manage-claude/claude-tag-api/domains
description: Allow or block Claude's requests to a host, and read, update, or delete a Bundle's domain entries.
featureMetadata:
  status: beta
  betaHeader: experimental-claude-tag-2026-10-21
---

> **Beta:** The Claude Tag API is available to Claude Enterprise organizations only.

A domain entry allows or blocks Claude’s network requests to the hosts that it names. Add entries to a [Claude Tag Bundle](https://platform.claude.com/docs/en/manage-claude/claude-tag-api/bundles) to control which services Claude can reach.

## When to use domain entries

Use domain entries when you:

* Want Claude to call a service that needs no credential, such as a status API
* Need to stop Claude’s requests to a host
* Must audit which hosts a Bundle allows or blocks

If the service needs a key or password, [add a credential](https://platform.claude.com/docs/en/manage-claude/claude-tag-api/credentials#add) instead. Requests that a credential matches need no domain entry.

## How domain entries work

Suppose Claude runs `curl` in your support channel to check `status.example.com`. The request goes through [Agent Proxy](https://claude.com/docs/claude-tag/concepts/glossary#agent-proxy), Claude Tag’s network layer. An allow entry that matches the request lets it through, and a block entry refuses it.

If several entries or credentials match, the [order of precedence](https://platform.claude.com/docs/en/manage-claude/claude-tag-api/domain-rules#order) puts a channel’s Bundles ahead of its workspace’s. At the same level, a block entry wins.

If nothing matches, Agent Proxy follows the network access setting of the [channel’s environment](https://claude.com/docs/claude-tag/concepts/glossary#environment), the sandbox that Claude works in. But if an entry names `status.example.com` and allows only some methods (the default) or paths, Agent Proxy refuses unmatched requests to that host.

## Before you begin

In addition to the [Claude Tag API prerequisites](https://platform.claude.com/docs/en/manage-claude/claude-tag-api#prerequisites), you need the following:

* **Scopes:** The Enterprise Admin API key in `ANTHROPIC_API_KEY` needs `read:claude_tag` to read and `write:claude_tag` to make changes.
* **A Bundle ID:** [Find a Bundle](https://platform.claude.com/docs/en/manage-claude/claude-tag-api/bundles#list-bundles) to get its `capp_` ID.
* **An attachment:** [Attach the Bundle](https://platform.claude.com/docs/en/manage-claude/claude-tag-api/bundles#attach) to each channel or workspace where its entries should apply.

## Allow a host

Add an allow entry to let Claude reach a host. By default, it allows only `GET`, `HEAD`, and `OPTIONS` requests on port 443.

<Warning>
  If the environment already allows the host, an [allow entry can take access away](https://platform.claude.com/docs/en/manage-claude/claude-tag-api/domain-rules#allow-side-effects), such as by breaking client certificates or refusing `POST` requests. To keep a method or port working, list it in the [match fields](https://platform.claude.com/docs/en/manage-claude/claude-tag-api/domain-rules#match).
</Warning>

Send the hosts with the `allow` action:

<CodeGroup>
  ```bash cURL
  curl -X POST "https://api.anthropic.com/v1/organizations/claude_tag/bundles/capp_011CZkZjLP1cWxj5EtMmdgbq/domains" \
    -H "content-type: application/json" \
    -H "x-api-key: $ANTHROPIC_API_KEY" \
    -H "anthropic-version: 2026-10-21" \
    -H "anthropic-beta: experimental-claude-tag-2026-10-21" \
    -d '{
      "match": {"hosts": ["status.example.com"]},
      "action": {"type": "allow"}
    }'
  ```

  ```bash CLI
  ant beta:organization:claude-tag:bundles:domains create \
    --bundle-id capp_011CZkZjLP1cWxj5EtMmdgbq \
    --match '{hosts: [status.example.com]}' \
    --action '{type: allow}'
  ```

  ```python Python
  client = anthropic.Anthropic()

  domain = client.beta.organization.claude_tag.bundles.domains.create(
      "capp_011CZkZjLP1cWxj5EtMmdgbq",
      match={"hosts": ["status.example.com"]},
      action={"type": "allow"},
  )

  print(domain.id)
  ```

  ```typescript TypeScript
  const client = new Anthropic();

  const domain = await client.beta.organization.claudeTag.bundles.domains.create(
    "capp_011CZkZjLP1cWxj5EtMmdgbq",
    {
      match: { hosts: ["status.example.com"] },
      action: { type: "allow" }
    }
  );

  console.log(domain.id);
  ```

  ```csharp C#
  using Anthropic.Models.Beta.Organization.ClaudeTag.Bundles.Domains;

  AnthropicClient client = new();

  var domain = await client.Beta.Organization.ClaudeTag.Bundles.Domains.Create(
      "capp_011CZkZjLP1cWxj5EtMmdgbq",
      new()
      {
          Match = new() { Hosts = ["status.example.com"] },
          Action = new BetaClaudeTagBundleDomainAllow(),
      }
  );

  Console.WriteLine(domain.ID);
  ```

  ```go Go
  client := anthropic.NewClient()

  domain, err := client.Beta.Organization.ClaudeTag.Bundles.Domains.New(
  	context.Background(),
  	"capp_011CZkZjLP1cWxj5EtMmdgbq",
  	anthropic.BetaOrganizationClaudeTagBundleDomainNewParams{
  		Match: anthropic.BetaClaudeTagBundleDomainMatchParam{
  			Hosts: []string{"status.example.com"},
  		},
  		Action: anthropic.BetaClaudeTagBundleDomainActionUnionParam{
  			OfAllow: &anthropic.BetaClaudeTagBundleDomainAllowParam{},
  		},
  	},
  )
  if err != nil {
  	log.Fatal(err)
  }

  fmt.Println(domain.ID)
  ```

  ```java Java
  import com.anthropic.models.beta.organization.claudetag.bundles.domains.BetaClaudeTagBundleDomainAllow;
  import com.anthropic.models.beta.organization.claudetag.bundles.domains.BetaClaudeTagBundleDomainMatchParam;
  import com.anthropic.models.beta.organization.claudetag.bundles.domains.DomainCreateParams;

  void main() {
      AnthropicClient client = AnthropicOkHttpClient.fromEnv();

      var match = BetaClaudeTagBundleDomainMatchParam.builder()
          .addHost("status.example.com")
          .build();
      var params = DomainCreateParams.builder()
          .match(match)
          .action(BetaClaudeTagBundleDomainAllow.builder().build())
          .build();
      var domain = client.beta().organization().claudeTag().bundles().domains()
          .create("capp_011CZkZjLP1cWxj5EtMmdgbq", params);

      IO.println(domain.id());
  }
  ```

  ```php PHP
  $client = new Client();

  $domain = $client->beta->organization->claudeTag->bundles->domains->create(
      bundleID: 'capp_011CZkZjLP1cWxj5EtMmdgbq',
      match: ['hosts' => ['status.example.com']],
      action: ['type' => 'allow'],
  );

  echo "{$domain->id}\n";
  ```

  ```ruby Ruby
  client = Anthropic::Client.new

  bundle_id = "capp_011CZkZjLP1cWxj5EtMmdgbq"
  domain = client.beta.organization.claude_tag.bundles.domains.create(
    bundle_id,
    match: { hosts: ["status.example.com"] },
    action: { type: :allow }
  )

  puts domain.id
  ```

  ```rust Rust
  use anthropic::{
      Client,
      types::beta::organization::claude_tag::bundles::domains::{
          BetaClaudeTagBundleDomainAction, BetaClaudeTagBundleDomainMatchParam, DomainCreateParams,
      },
  };

  #[tokio::main]
  async fn main() -> anthropic::Result<()> {
      // cargo add anthropic --features admin
      let client = Client::from_env()?;

      let params = DomainCreateParams::builder()
          .bundle_id("capp_011CZkZjLP1cWxj5EtMmdgbq")
          .request_match(BetaClaudeTagBundleDomainMatchParam::new([
              "status.example.com",
          ]))
          .action(BetaClaudeTagBundleDomainAction::allow())
          .build();
      let domain = client
          .beta()
          .organization()
          .claude_tag()
          .bundles()
          .domains()
          .create(params)
          .await?;

      println!("{}", domain.id);
      Ok(())
  }
  ```
</CodeGroup>

The response is the entry with its ID and the defaults filled in:

```json Response
{
  "type": "bundle_domain",
  "id": "apr_01Tk7mWb4XcQ9dF2yLs8Vn3e",
  "bundle_id": "capp_011CZkZjLP1cWxj5EtMmdgbq",
  "match": {
    "hosts": ["status.example.com"],
    "ports": [443],
    "methods": ["GET", "HEAD", "OPTIONS"],
    "path_patterns": null,
    "condition": null
  },
  "action": { "type": "allow" },
  "read_only": false,
  "created_at": "2026-12-16T10:12:45Z",
  "updated_at": "2026-12-16T10:12:45Z"
}
```

To match subdomains, use a [wildcard host](https://platform.claude.com/docs/en/manage-claude/claude-tag-api/domain-rules#hosts). To match only some paths, add [path patterns](https://platform.claude.com/docs/en/manage-claude/claude-tag-api/domain-rules#path-patterns).

If your request fails, see [Claude Tag API troubleshooting](https://platform.claude.com/docs/en/manage-claude/claude-tag-api/troubleshooting#domain-errors).

## Block a host

Add a block entry to refuse requests to a host that Claude could otherwise reach. By default, it matches every port, method, and path.

<Warning>
  A block entry doesn’t stop every way of reaching a host, such as opening a page with Claude’s fetch tool. Before you rely on one, check the [requests that domain entries don’t cover](https://platform.claude.com/docs/en/manage-claude/claude-tag-api/domain-rules#not-covered).
</Warning>

Send the hosts with the `block` action:

<CodeGroup>
  ```bash cURL
  curl -X POST "https://api.anthropic.com/v1/organizations/claude_tag/bundles/capp_011CZkZjLP1cWxj5EtMmdgbq/domains" \
    -H "content-type: application/json" \
    -H "x-api-key: $ANTHROPIC_API_KEY" \
    -H "anthropic-version: 2026-10-21" \
    -H "anthropic-beta: experimental-claude-tag-2026-10-21" \
    -d '{
      "match": {"hosts": ["uploads.example.com"]},
      "action": {"type": "block"}
    }'
  ```

  ```bash CLI
  ant beta:organization:claude-tag:bundles:domains create \
    --bundle-id capp_011CZkZjLP1cWxj5EtMmdgbq \
    --match '{hosts: [uploads.example.com]}' \
    --action '{type: block}'
  ```

  ```python Python
  client = anthropic.Anthropic()

  domain = client.beta.organization.claude_tag.bundles.domains.create(
      "capp_011CZkZjLP1cWxj5EtMmdgbq",
      match={"hosts": ["uploads.example.com"]},
      action={"type": "block"},
  )

  print(domain.id)
  ```

  ```typescript TypeScript
  const client = new Anthropic();

  const domain = await client.beta.organization.claudeTag.bundles.domains.create(
    "capp_011CZkZjLP1cWxj5EtMmdgbq",
    {
      match: { hosts: ["uploads.example.com"] },
      action: { type: "block" }
    }
  );

  console.log(domain.id);
  ```

  ```csharp C#
  using Anthropic.Models.Beta.Organization.ClaudeTag.Bundles.Domains;

  AnthropicClient client = new();

  var domain = await client.Beta.Organization.ClaudeTag.Bundles.Domains.Create(
      "capp_011CZkZjLP1cWxj5EtMmdgbq",
      new()
      {
          Match = new() { Hosts = ["uploads.example.com"] },
          Action = new BetaClaudeTagBundleDomainBlock(),
      }
  );

  Console.WriteLine(domain.ID);
  ```

  ```go Go
  client := anthropic.NewClient()

  domain, err := client.Beta.Organization.ClaudeTag.Bundles.Domains.New(
  	context.Background(),
  	"capp_011CZkZjLP1cWxj5EtMmdgbq",
  	anthropic.BetaOrganizationClaudeTagBundleDomainNewParams{
  		Match: anthropic.BetaClaudeTagBundleDomainMatchParam{
  			Hosts: []string{"uploads.example.com"},
  		},
  		Action: anthropic.BetaClaudeTagBundleDomainActionUnionParam{
  			OfBlock: &anthropic.BetaClaudeTagBundleDomainBlockParam{},
  		},
  	},
  )
  if err != nil {
  	log.Fatal(err)
  }

  fmt.Println(domain.ID)
  ```

  ```java Java
  import com.anthropic.models.beta.organization.claudetag.bundles.domains.BetaClaudeTagBundleDomainBlock;
  import com.anthropic.models.beta.organization.claudetag.bundles.domains.BetaClaudeTagBundleDomainMatchParam;
  import com.anthropic.models.beta.organization.claudetag.bundles.domains.DomainCreateParams;

  void main() {
      AnthropicClient client = AnthropicOkHttpClient.fromEnv();

      var match = BetaClaudeTagBundleDomainMatchParam.builder()
          .addHost("uploads.example.com")
          .build();
      var params = DomainCreateParams.builder()
          .match(match)
          .action(BetaClaudeTagBundleDomainBlock.builder().build())
          .build();
      var domain = client.beta().organization().claudeTag().bundles().domains()
          .create("capp_011CZkZjLP1cWxj5EtMmdgbq", params);

      IO.println(domain.id());
  }
  ```

  ```php PHP
  $client = new Client();

  $domain = $client->beta->organization->claudeTag->bundles->domains->create(
      bundleID: 'capp_011CZkZjLP1cWxj5EtMmdgbq',
      match: ['hosts' => ['uploads.example.com']],
      action: ['type' => 'block'],
  );

  echo "{$domain->id}\n";
  ```

  ```ruby Ruby
  client = Anthropic::Client.new

  bundle_id = "capp_011CZkZjLP1cWxj5EtMmdgbq"
  domain = client.beta.organization.claude_tag.bundles.domains.create(
    bundle_id,
    match: { hosts: ["uploads.example.com"] },
    action: { type: :block }
  )

  puts domain.id
  ```

  ```rust Rust
  use anthropic::{
      Client,
      types::beta::organization::claude_tag::bundles::domains::{
          BetaClaudeTagBundleDomainAction, BetaClaudeTagBundleDomainMatchParam, DomainCreateParams,
      },
  };

  #[tokio::main]
  async fn main() -> anthropic::Result<()> {
      let client = Client::from_env()?;

      let params = DomainCreateParams::builder()
          .bundle_id("capp_011CZkZjLP1cWxj5EtMmdgbq")
          .request_match(BetaClaudeTagBundleDomainMatchParam::new([
              "uploads.example.com",
          ]))
          .action(BetaClaudeTagBundleDomainAction::block())
          .build();
      let domain = client
          .beta()
          .organization()
          .claude_tag()
          .bundles()
          .domains()
          .create(params)
          .await?;

      println!("{}", domain.id);
      Ok(())
  }
  ```
</CodeGroup>

A channel’s Bundle can allow a host that its workspace’s Bundle blocks, so check every Bundle to [keep a host blocked everywhere](https://platform.claude.com/docs/en/manage-claude/claude-tag-api/domain-rules#blocked-everywhere).

[Blocking only part of a host](https://platform.claude.com/docs/en/manage-claude/claude-tag-api/domain-rules#block-side-effects) is less dependable and can break some tools.

## Read a Bundle’s domain entries

List the entries to audit them or find an ID:

<CodeGroup>
  ```bash cURL
  curl "https://api.anthropic.com/v1/organizations/claude_tag/bundles/capp_011CZkZjLP1cWxj5EtMmdgbq/domains" \
    -H "x-api-key: $ANTHROPIC_API_KEY" \
    -H "anthropic-version: 2026-10-21" \
    -H "anthropic-beta: experimental-claude-tag-2026-10-21"
  ```

  ```bash CLI
  ant beta:organization:claude-tag:bundles:domains list \
    --bundle-id capp_011CZkZjLP1cWxj5EtMmdgbq
  ```

  ```python Python
  client = anthropic.Anthropic()

  domains = client.beta.organization.claude_tag.bundles.domains.list(
      "capp_011CZkZjLP1cWxj5EtMmdgbq"
  )

  # Automatically fetches more pages as needed.
  for domain in domains:
      print(domain.id, domain.match.hosts)
  ```

  ```typescript TypeScript
  const client = new Anthropic();

  const domains = await client.beta.organization.claudeTag.bundles.domains.list(
    "capp_011CZkZjLP1cWxj5EtMmdgbq"
  );

  for await (const domain of domains) {
    console.log(domain.id, domain.match.hosts);
  }
  ```

  ```csharp C#
  AnthropicClient client = new();

  var page = await client.Beta.Organization.ClaudeTag.Bundles.Domains.List(
      "capp_011CZkZjLP1cWxj5EtMmdgbq"
  );

  await foreach (var domain in page.Paginate())
  {
      Console.WriteLine($"{domain.ID} {string.Join(", ", domain.Match.Hosts)}");
  }
  ```

  ```go Go
  client := anthropic.NewClient()

  domains := client.Beta.Organization.ClaudeTag.Bundles.Domains.ListAutoPaging(
  	context.Background(),
  	"capp_011CZkZjLP1cWxj5EtMmdgbq",
  	anthropic.BetaOrganizationClaudeTagBundleDomainListParams{},
  )

  for domains.Next() {
  	domain := domains.Current()
  	fmt.Println(domain.ID, domain.Match.Hosts)
  }
  if err := domains.Err(); err != nil {
  	log.Fatal(err)
  }
  ```

  ```java Java
  AnthropicClient client = AnthropicOkHttpClient.fromEnv();

  var domains = client.beta().organization().claudeTag().bundles().domains()
      .list("capp_011CZkZjLP1cWxj5EtMmdgbq");

  for (var domain : domains.autoPager()) {
      IO.println(domain.id() + " " + domain.match().hosts());
  }
  ```

  ```php PHP
  $client = new Client();

  $domains = $client->beta->organization->claudeTag->bundles->domains->list(
      bundleID: 'capp_011CZkZjLP1cWxj5EtMmdgbq',
  );

  // Automatically fetches more pages as needed.
  foreach ($domains->pagingEachItem() as $domain) {
      echo "{$domain->id} " . json_encode($domain->match->hosts) . "\n";
  }
  ```

  ```ruby Ruby
  client = Anthropic::Client.new

  bundle_id = "capp_011CZkZjLP1cWxj5EtMmdgbq"
  page = client.beta.organization.claude_tag.bundles.domains.list(bundle_id)

  page.auto_paging_each do |domain|
    puts "#{domain.id} #{domain.match.hosts}"
  end
  ```

  ```rust Rust
  let client = Client::from_env()?;

  let params = DomainListParams::new("capp_011CZkZjLP1cWxj5EtMmdgbq");
  let mut domains = client
      .beta()
      .organization()
      .claude_tag()
      .bundles()
      .domains()
      .list(params)
      .auto_pager();

  // Automatically fetches more pages as needed.
  while let Some(domain) = domains.try_next().await? {
      println!("{} {}", domain.id, domain.request_match.hosts.join(", "));
  }
  ```
</CodeGroup>

The response is a [paginated list](https://platform.claude.com/docs/en/manage-claude/claude-tag-api/rules-and-limits#pagination), newest first. It includes entries added in claude.ai. Some can be [read-only entries](https://platform.claude.com/docs/en/manage-claude/claude-tag-api/domain-rules#read-only), which the API can’t update or delete.

The list leaves out hosts that credentials allow, so also [read the Bundle’s credentials](https://platform.claude.com/docs/en/manage-claude/claude-tag-api/credentials#read).

To read one entry, send its ID:

<CodeGroup>
  ```bash cURL
  curl "https://api.anthropic.com/v1/organizations/claude_tag/bundles/capp_011CZkZjLP1cWxj5EtMmdgbq/domains/apr_01Tk7mWb4XcQ9dF2yLs8Vn3e" \
    -H "x-api-key: $ANTHROPIC_API_KEY" \
    -H "anthropic-version: 2026-10-21" \
    -H "anthropic-beta: experimental-claude-tag-2026-10-21"
  ```

  ```bash CLI
  ant beta:organization:claude-tag:bundles:domains retrieve \
    --bundle-id capp_011CZkZjLP1cWxj5EtMmdgbq \
    --domain-id apr_01Tk7mWb4XcQ9dF2yLs8Vn3e
  ```

  ```python Python
  client = anthropic.Anthropic()

  domain = client.beta.organization.claude_tag.bundles.domains.retrieve(
      "apr_01Tk7mWb4XcQ9dF2yLs8Vn3e",
      bundle_id="capp_011CZkZjLP1cWxj5EtMmdgbq",
  )

  print(domain.match.hosts)
  ```

  ```typescript TypeScript
  const client = new Anthropic();

  const domain = await client.beta.organization.claudeTag.bundles.domains.retrieve(
    "apr_01Tk7mWb4XcQ9dF2yLs8Vn3e",
    { bundle_id: "capp_011CZkZjLP1cWxj5EtMmdgbq" }
  );

  console.log(domain.match.hosts);
  ```

  ```csharp C#
  AnthropicClient client = new();

  var domain = await client.Beta.Organization.ClaudeTag.Bundles.Domains.Retrieve(
      "apr_01Tk7mWb4XcQ9dF2yLs8Vn3e",
      new() { BundleID = "capp_011CZkZjLP1cWxj5EtMmdgbq" }
  );

  Console.WriteLine(string.Join(", ", domain.Match.Hosts));
  ```

  ```go Go
  client := anthropic.NewClient()

  domain, err := client.Beta.Organization.ClaudeTag.Bundles.Domains.Get(
  	context.Background(),
  	"apr_01Tk7mWb4XcQ9dF2yLs8Vn3e",
  	anthropic.BetaOrganizationClaudeTagBundleDomainGetParams{
  		BundleID: "capp_011CZkZjLP1cWxj5EtMmdgbq",
  	},
  )
  if err != nil {
  	log.Fatal(err)
  }

  fmt.Println(domain.Match.Hosts)
  ```

  ```java Java
  import com.anthropic.models.beta.organization.claudetag.bundles.domains.DomainRetrieveParams;

  void main() {
      AnthropicClient client = AnthropicOkHttpClient.fromEnv();

      var params = DomainRetrieveParams.builder()
          .bundleId("capp_011CZkZjLP1cWxj5EtMmdgbq")
          .build();
      var domain = client.beta().organization().claudeTag().bundles().domains()
          .retrieve("apr_01Tk7mWb4XcQ9dF2yLs8Vn3e", params);

      IO.println(domain.match().hosts());
  }
  ```

  ```php PHP
  $client = new Client();

  $domain = $client->beta->organization->claudeTag->bundles->domains->retrieve(
      domainID: 'apr_01Tk7mWb4XcQ9dF2yLs8Vn3e',
      bundleID: 'capp_011CZkZjLP1cWxj5EtMmdgbq',
  );

  echo json_encode($domain->match->hosts) . "\n";
  ```

  ```ruby Ruby
  client = Anthropic::Client.new

  bundle_id = "capp_011CZkZjLP1cWxj5EtMmdgbq"
  domain_id = "apr_01Tk7mWb4XcQ9dF2yLs8Vn3e"
  domain = client.beta.organization.claude_tag.bundles.domains.retrieve(
    domain_id,
    bundle_id: bundle_id
  )

  puts domain.match.hosts
  ```

  ```rust Rust
  let client = Client::from_env()?;

  let params = DomainRetrieveParams::builder()
      .bundle_id("capp_011CZkZjLP1cWxj5EtMmdgbq")
      .domain_id("apr_01Tk7mWb4XcQ9dF2yLs8Vn3e")
      .build();
  let domain = client
      .beta()
      .organization()
      .claude_tag()
      .bundles()
      .domains()
      .retrieve(params)
      .await?;

  println!("{}", domain.request_match.hosts.join(", "));
  ```
</CodeGroup>

## Update a domain entry

Update an entry to change which requests it matches. Fields that you leave out keep their values, and each list that you send replaces the stored list. This request keeps the hosts and adds `POST` to the methods:

<CodeGroup>
  ```bash cURL
  curl -X POST "https://api.anthropic.com/v1/organizations/claude_tag/bundles/capp_011CZkZjLP1cWxj5EtMmdgbq/domains/apr_01Tk7mWb4XcQ9dF2yLs8Vn3e" \
    -H "content-type: application/json" \
    -H "x-api-key: $ANTHROPIC_API_KEY" \
    -H "anthropic-version: 2026-10-21" \
    -H "anthropic-beta: experimental-claude-tag-2026-10-21" \
    -d '{"match": {"methods": ["GET", "HEAD", "OPTIONS", "POST"]}}'
  ```

  ```bash CLI
  ant beta:organization:claude-tag:bundles:domains update \
    --bundle-id capp_011CZkZjLP1cWxj5EtMmdgbq \
    --domain-id apr_01Tk7mWb4XcQ9dF2yLs8Vn3e \
    --match '{methods: [GET, HEAD, OPTIONS, POST]}'
  ```

  ```python Python
  client = anthropic.Anthropic()

  domain = client.beta.organization.claude_tag.bundles.domains.update(
      "apr_01Tk7mWb4XcQ9dF2yLs8Vn3e",
      bundle_id="capp_011CZkZjLP1cWxj5EtMmdgbq",
      match={"methods": ["GET", "HEAD", "OPTIONS", "POST"]},
  )

  print(domain.match.methods)
  ```

  ```typescript TypeScript
  const client = new Anthropic();

  const domain = await client.beta.organization.claudeTag.bundles.domains.update(
    "apr_01Tk7mWb4XcQ9dF2yLs8Vn3e",
    {
      bundle_id: "capp_011CZkZjLP1cWxj5EtMmdgbq",
      match: { methods: ["GET", "HEAD", "OPTIONS", "POST"] }
    }
  );

  console.log(domain.match.methods);
  ```

  ```csharp C#
  using Anthropic.Models.Beta.Organization.ClaudeTag.Bundles.Domains;

  AnthropicClient client = new();

  var domain = await client.Beta.Organization.ClaudeTag.Bundles.Domains.Update(
      "apr_01Tk7mWb4XcQ9dF2yLs8Vn3e",
      new()
      {
          BundleID = "capp_011CZkZjLP1cWxj5EtMmdgbq",
          Match = new()
          {
              Methods =
              [
                  BetaClaudeTagBundleDomainMethod.Get,
                  BetaClaudeTagBundleDomainMethod.Head,
                  BetaClaudeTagBundleDomainMethod.Options,
                  BetaClaudeTagBundleDomainMethod.Post,
              ],
          },
      }
  );

  Console.WriteLine(string.Join(", ", domain.Match.Methods ?? []));
  ```

  ```go Go
  client := anthropic.NewClient()

  domain, err := client.Beta.Organization.ClaudeTag.Bundles.Domains.Update(
  	context.Background(),
  	"apr_01Tk7mWb4XcQ9dF2yLs8Vn3e",
  	anthropic.BetaOrganizationClaudeTagBundleDomainUpdateParams{
  		BundleID: "capp_011CZkZjLP1cWxj5EtMmdgbq",
  		Match: anthropic.BetaClaudeTagBundleDomainMatchUpdateParam{
  			Methods: []anthropic.BetaClaudeTagBundleDomainMethod{
  				anthropic.BetaClaudeTagBundleDomainMethodGet,
  				anthropic.BetaClaudeTagBundleDomainMethodHead,
  				anthropic.BetaClaudeTagBundleDomainMethodOptions,
  				anthropic.BetaClaudeTagBundleDomainMethodPost,
  			},
  		},
  	},
  )
  if err != nil {
  	log.Fatal(err)
  }

  fmt.Println(domain.Match.Methods)
  ```

  ```java Java
  import com.anthropic.models.beta.organization.claudetag.bundles.domains.BetaClaudeTagBundleDomainMatchUpdate;
  import com.anthropic.models.beta.organization.claudetag.bundles.domains.BetaClaudeTagBundleDomainMethod;
  import com.anthropic.models.beta.organization.claudetag.bundles.domains.DomainUpdateParams;

  void main() {
      AnthropicClient client = AnthropicOkHttpClient.fromEnv();

      var match = BetaClaudeTagBundleDomainMatchUpdate.builder()
          .methods(List.of(
              BetaClaudeTagBundleDomainMethod.GET,
              BetaClaudeTagBundleDomainMethod.HEAD,
              BetaClaudeTagBundleDomainMethod.OPTIONS,
              BetaClaudeTagBundleDomainMethod.POST))
          .build();
      var params = DomainUpdateParams.builder()
          .bundleId("capp_011CZkZjLP1cWxj5EtMmdgbq")
          .match(match)
          .build();
      var domain = client.beta().organization().claudeTag().bundles().domains()
          .update("apr_01Tk7mWb4XcQ9dF2yLs8Vn3e", params);

      IO.println(domain.match().methods().orElse(null));
  }
  ```

  ```php PHP
  $client = new Client();

  $domain = $client->beta->organization->claudeTag->bundles->domains->update(
      domainID: 'apr_01Tk7mWb4XcQ9dF2yLs8Vn3e',
      bundleID: 'capp_011CZkZjLP1cWxj5EtMmdgbq',
      match: ['methods' => ['GET', 'HEAD', 'OPTIONS', 'POST']],
  );

  echo json_encode($domain->match->methods) . "\n";
  ```

  ```ruby Ruby
  client = Anthropic::Client.new

  bundle_id = "capp_011CZkZjLP1cWxj5EtMmdgbq"
  domain_id = "apr_01Tk7mWb4XcQ9dF2yLs8Vn3e"
  domain = client.beta.organization.claude_tag.bundles.domains.update(
    domain_id,
    bundle_id: bundle_id,
    match: { http_methods: [:GET, :HEAD, :OPTIONS, :POST] }
  )

  puts domain.match.http_methods
  ```

  ```rust Rust
  use anthropic::{
      Client,
      types::beta::organization::claude_tag::bundles::domains::{
          BetaClaudeTagBundleDomainMatchUpdate, BetaClaudeTagBundleDomainMethod, DomainUpdateParams,
      },
  };

  #[tokio::main]
  async fn main() -> anthropic::Result<()> {
      let client = Client::from_env()?;

      let methods = [
          BetaClaudeTagBundleDomainMethod::Get,
          BetaClaudeTagBundleDomainMethod::Head,
          BetaClaudeTagBundleDomainMethod::Options,
          BetaClaudeTagBundleDomainMethod::Post,
      ];
      let params = DomainUpdateParams::builder()
          .bundle_id("capp_011CZkZjLP1cWxj5EtMmdgbq")
          .domain_id("apr_01Tk7mWb4XcQ9dF2yLs8Vn3e")
          .request_match(BetaClaudeTagBundleDomainMatchUpdate::new().methods(methods))
          .build();
      let domain = client
          .beta()
          .organization()
          .claude_tag()
          .bundles()
          .domains()
          .update(params)
          .await?;

      for method in domain.request_match.methods.iter().flatten() {
          println!("{method}");
      }
      Ok(())
  }
  ```
</CodeGroup>

The entry keeps its ID. [Switching between allow and block](https://platform.claude.com/docs/en/manage-claude/claude-tag-api/domain-rules#updates) requires more fields.

## Delete a domain entry

After you delete an entry, the remaining entries, credentials, and environment determine whether Claude can reach its hosts.

<Warning>
  Deleting either kind of entry can widen Claude’s access, because the environment might allow requests that the entry stopped.
</Warning>

Send the entry’s ID:

<CodeGroup>
  ```bash cURL
  curl -X DELETE "https://api.anthropic.com/v1/organizations/claude_tag/bundles/capp_011CZkZjLP1cWxj5EtMmdgbq/domains/apr_01Tk7mWb4XcQ9dF2yLs8Vn3e" \
    -H "x-api-key: $ANTHROPIC_API_KEY" \
    -H "anthropic-version: 2026-10-21" \
    -H "anthropic-beta: experimental-claude-tag-2026-10-21"
  ```

  ```bash CLI
  ant beta:organization:claude-tag:bundles:domains delete \
    --bundle-id capp_011CZkZjLP1cWxj5EtMmdgbq \
    --domain-id apr_01Tk7mWb4XcQ9dF2yLs8Vn3e
  ```

  ```python Python
  client = anthropic.Anthropic()

  deleted = client.beta.organization.claude_tag.bundles.domains.delete(
      "apr_01Tk7mWb4XcQ9dF2yLs8Vn3e",
      bundle_id="capp_011CZkZjLP1cWxj5EtMmdgbq",
  )

  print(deleted.bundle_domain_id)
  ```

  ```typescript TypeScript
  const client = new Anthropic();

  const deleted = await client.beta.organization.claudeTag.bundles.domains.delete(
    "apr_01Tk7mWb4XcQ9dF2yLs8Vn3e",
    { bundle_id: "capp_011CZkZjLP1cWxj5EtMmdgbq" }
  );

  console.log(deleted.bundle_domain_id);
  ```

  ```csharp C#
  AnthropicClient client = new();

  var deleted = await client.Beta.Organization.ClaudeTag.Bundles.Domains.Delete(
      "apr_01Tk7mWb4XcQ9dF2yLs8Vn3e",
      new() { BundleID = "capp_011CZkZjLP1cWxj5EtMmdgbq" }
  );

  Console.WriteLine(deleted.BundleDomainID);
  ```

  ```go Go
  client := anthropic.NewClient()

  deleted, err := client.Beta.Organization.ClaudeTag.Bundles.Domains.Delete(
  	context.Background(),
  	"apr_01Tk7mWb4XcQ9dF2yLs8Vn3e",
  	anthropic.BetaOrganizationClaudeTagBundleDomainDeleteParams{
  		BundleID: "capp_011CZkZjLP1cWxj5EtMmdgbq",
  	},
  )
  if err != nil {
  	log.Fatal(err)
  }

  fmt.Println(deleted.BundleDomainID)
  ```

  ```java Java
  import com.anthropic.models.beta.organization.claudetag.bundles.domains.DomainDeleteParams;

  void main() {
      AnthropicClient client = AnthropicOkHttpClient.fromEnv();

      var params = DomainDeleteParams.builder()
          .bundleId("capp_011CZkZjLP1cWxj5EtMmdgbq")
          .build();
      var deleted = client.beta().organization().claudeTag().bundles().domains()
          .delete("apr_01Tk7mWb4XcQ9dF2yLs8Vn3e", params);

      IO.println(deleted.bundleDomainId());
  }
  ```

  ```php PHP
  $client = new Client();

  $deleted = $client->beta->organization->claudeTag->bundles->domains->delete(
      domainID: 'apr_01Tk7mWb4XcQ9dF2yLs8Vn3e',
      bundleID: 'capp_011CZkZjLP1cWxj5EtMmdgbq',
  );

  echo "{$deleted->bundleDomainID}\n";
  ```

  ```ruby Ruby
  client = Anthropic::Client.new

  bundle_id = "capp_011CZkZjLP1cWxj5EtMmdgbq"
  domain_id = "apr_01Tk7mWb4XcQ9dF2yLs8Vn3e"
  deleted = client.beta.organization.claude_tag.bundles.domains.delete(
    domain_id,
    bundle_id: bundle_id
  )

  puts deleted.bundle_domain_id
  ```

  ```rust Rust
  let client = Client::from_env()?;

  let params = DomainDeleteParams::builder()
      .bundle_id("capp_011CZkZjLP1cWxj5EtMmdgbq")
      .domain_id("apr_01Tk7mWb4XcQ9dF2yLs8Vn3e")
      .build();
  let deleted = client
      .beta()
      .organization()
      .claude_tag()
      .bundles()
      .domains()
      .delete(params)
      .await?;

  println!("{}", deleted.bundle_domain_id);
  ```
</CodeGroup>

The response confirms the deletion:

```json Response
{
  "type": "bundle_domain_deleted",
  "bundle_domain_id": "apr_01Tk7mWb4XcQ9dF2yLs8Vn3e"
}
```

## Considerations

Plan for the following:

* **The API can widen Claude’s network access:** An Enterprise Admin API key with the `write:claude_tag` scope can allow hosts and delete block entries that aren’t read-only, whoever added them. Limit who holds such a key.
* **A block entry can prevent new credentials:** If any of your Bundles blocks a host on port 443, adding a credential for that host returns [`credential_host_restricted`](https://platform.claude.com/docs/en/manage-claude/claude-tag-api/troubleshooting#credential-host-restricted). Existing credentials follow the order of precedence.
* **Entries need Agent Proxy:** A [self-hosted environment](https://platform.claude.com/docs/en/manage-claude/claude-tag-api/domain-rules#self-hosted) might bypass it.
* **Changes affect work in progress:** They reach existing and new Slack threads within about a minute.
* **Some organizations can’t add or update entries:** [Organizations with restricted changes](https://platform.claude.com/docs/en/manage-claude/claude-tag-api/bundle-rules-and-limits#restricted-organizations) include ones that store data outside the US.
* **Some Bundles change only in claude.ai:** [Bundles that the API can’t change](https://platform.claude.com/docs/en/manage-claude/claude-tag-api/bundle-rules-and-limits#claude-ai-only) include the one that an [on-call setup](https://claude.com/docs/claude-tag/admins/setup-oncall) attaches.

## Reference

<CardGroup cols={2}>
  <Card title="Claude Tag domain fields and rules" icon="list" href="https://platform.claude.com/docs/en/manage-claude/claude-tag-api/domain-rules">
    Look up endpoints, match fields, the order of precedence, and limits
  </Card>

  <Card title="Claude Tag Activity Feed events" icon="clock" href="https://platform.claude.com/docs/en/manage-claude/claude-tag-api/activity-feed-events">
    Look up the events that a domain change records
  </Card>
</CardGroup>