---
title: Claude Tag read-only mode
url: https://platform.claude.com/docs/en/manage-claude/claude-tag-api/read-only-mode
description: Stop most manual changes in claude.ai and Slack so your pipeline is the main source of settings.
featureMetadata:
  status: beta
  betaHeader: experimental-claude-tag-2026-10-21
---

> **Beta:** The Claude Tag API is available to Claude Enterprise organizations only.

Read-only mode is an organization setting that limits manual changes to Claude Tag in claude.ai and Slack. It helps keep Claude behaving as set by your pipeline: the scripts or [Terraform configuration](https://platform.claude.com/docs/en/manage-claude/claude-tag-api/terraform) that call the [Claude Tag API](https://platform.claude.com/docs/en/manage-claude/claude-tag-api).

## When to use read-only mode

Use read-only mode when you:

* Want changes to Claude’s settings to go through your pipeline
* Find that people’s changes undo what your pipeline set

## How read-only mode works

Suppose your pipeline turns Claude off in a channel, and a person then turns Claude on in claude.ai. While read-only mode is off, the person’s change stands until your pipeline sets the value again. While the mode is on, claude.ai refuses the change.

Read-only mode makes claude.ai and Slack refuse these kinds of change by a person, even an organization owner:

* Turning Claude on or off
* Changing other [setting values](https://platform.claude.com/docs/en/manage-claude/claude-tag-api/setting-values#settings), such as instructions and the model
* Attaching and detaching [Claude Tag Bundles](https://platform.claude.com/docs/en/manage-claude/claude-tag-api/bundles), which give Claude access to things such as repositories
* Setting up or removing a channel in claude.ai’s administrative settings
* Disconnecting a Slack workspace in claude.ai

[Claude Tag read-only mode rules](https://platform.claude.com/docs/en/manage-claude/claude-tag-api/read-only-mode-rules) lists the exceptions. For example, people can still edit what a Bundle holds.

Every API endpoint responds the same way whether read-only mode is on or off.

## Turn on read-only mode

Ask an organization owner to turn on **API / Terraform read-only mode** in claude.ai. It’s on the [**Advanced** tab of Claude Tag’s **Slack** page](https://claude.ai/admin-settings/claude-tag/channels/slack?scopeTab=advanced). Despite its label, the mode limits people, not the API or Terraform.

No endpoint reads or changes the mode, so an owner checks it or turns it off there too.

## Considerations

Read-only mode has two limits to plan for:

* **People can still widen Claude’s access:** Read-only mode allows some [Bundle changes](https://platform.claude.com/docs/en/manage-claude/claude-tag-api/read-only-mode-rules#bundle-changes). To catch some of them, have your pipeline compare each Bundle’s repositories, plugins, credentials, and domains with what it set.
* **Some refused changes have no endpoint:** For [changes that the API can’t make either](https://platform.claude.com/docs/en/manage-claude/claude-tag-api/read-only-mode-rules#needs-mode-off), such as disconnecting a workspace, an owner must turn read-only mode off. It refuses nothing until an owner turns it back on.

## Reference

<CardGroup cols={2}>
  <Card title="Claude Tag read-only mode rules" icon="lock" href="https://platform.claude.com/docs/en/manage-claude/claude-tag-api/read-only-mode-rules">
    Look up which manual changes the mode refuses and allows
  </Card>

  <Card title="Claude Tag setting values and inheritance" icon="sliders" href="https://platform.claude.com/docs/en/manage-claude/claude-tag-api/setting-values">
    Look up each setting’s values, limits, and inheritance rule
  </Card>
</CardGroup>