---
title: Claude Tag Activity Feed events
url: https://platform.claude.com/docs/en/manage-claude/claude-tag-api/activity-feed-events
description: The events that a Claude Tag change records and how to read their fields.
featureMetadata:
  status: beta
  betaHeader: experimental-claude-tag-2026-10-21
---

> **Beta:** The Claude Tag API is available to Claude Enterprise organizations only.

A change to Claude Tag records the same Activity Feed events whether it’s made with the [Claude Tag API](https://platform.claude.com/docs/en/manage-claude/claude-tag-api) or in claude.ai. A few changes, such as [replacing a secret](https://platform.claude.com/docs/en/manage-claude/claude-tag-api/activity-feed-events#replaced-secrets), are exceptions. [Query the Activity Feed](https://platform.claude.com/docs/en/manage-claude/compliance-activity-feed) once to find changes made in either place.

## When a change is recorded

The Activity Feed records a change while the [Compliance API](https://platform.claude.com/docs/en/manage-claude/compliance-api) is on for your organization. It records nothing for the following:

* Changes made before the Compliance API was first turned on or while it’s off
* `GET` requests
* Requests that change nothing, unless they [send a secret](https://platform.claude.com/docs/en/manage-claude/claude-tag-api/activity-feed-events#replaced-secrets)
* Requests refused before anything is stored

If a request to change a [Claude Tag Bundle](https://platform.claude.com/docs/en/manage-claude/claude-tag-api/bundles) returns `503`, the feed might not match what was stored:

* **Repositories:** The request can record an event whose [list of repository changes](https://platform.claude.com/docs/en/manage-claude/claude-tag-api/activity-feed-events#repository-changes) is empty.
* **Plugins:** The request might record no event.
* **Credentials and domain entries:** The request can record events even if nothing was stored.

To check, read the Bundle’s [repository lists](https://platform.claude.com/docs/en/manage-claude/claude-tag-bundle-repositories#read), [plugin list](https://platform.claude.com/docs/en/manage-claude/claude-tag-bundle-plugins#read), [credential list](https://platform.claude.com/docs/en/manage-claude/claude-tag-api/credentials#read), or [domain entries](https://platform.claude.com/docs/en/manage-claude/claude-tag-api/domains#read).

## Event types

In event names, an agent is a Slack channel or Slack workspace, and a proxy profile is a Bundle. A proxy rule is either a [domain entry](https://platform.claude.com/docs/en/manage-claude/claude-tag-api/domains) or the hosts and paths that get a [Bundle credential](https://platform.claude.com/docs/en/manage-claude/claude-tag-api/credentials).

| Event | Recorded when |
| ----- | ----- |
| `ccr_agent_created` | A channel or workspace is [set up](https://platform.claude.com/docs/en/manage-claude/claude-tag-api/channel-rules#set-up-and-ownership) |
| `ccr_agent_slack_binding_created` | A channel or workspace is set up and tied to its Slack IDs |
| `ccr_agent_updated` | A setting changes on a channel or workspace |
| `ccr_agent_deleted` | A channel or workspace is removed |
| `ccr_agent_proxy_profile_bound` | A Bundle is attached |
| `ccr_agent_proxy_profile_unbound` | A Bundle is detached |
| `ccr_agent_proxy_profile_updated` | A Bundle’s instructions, repositories, or plugins change |
| `ccr_agent_proxy_credential_created` | A credential is added |
| `ccr_agent_proxy_credential_updated` | A credential’s name, hosts, or `auth` change |
| `ccr_agent_proxy_credential_rotated` | A credential’s secret is replaced outside the API, as listed in [Replaced secrets](https://platform.claude.com/docs/en/manage-claude/claude-tag-api/activity-feed-events#replaced-secrets) |
| `ccr_agent_proxy_credential_deleted` | A credential is deleted |
| `ccr_agent_proxy_rule_created` | A domain entry or a credential is added |
| `ccr_agent_proxy_rule_updated` | A domain entry changes, or a credential’s hosts or paths change |
| `ccr_agent_proxy_rule_deleted` | A domain entry or a credential is deleted |

These rules also apply:

* A request that sets a channel up records both setup events. That includes one that returns a [channel setup error](https://platform.claude.com/docs/en/manage-claude/claude-tag-api/troubleshooting#setup-settings-refused), because it set the channel up first.
* Attaching a Bundle with the API records only `ccr_agent_proxy_profile_bound`.
* Adding or deleting a credential, or changing its hosts, records both a credential event and a rule event.
* Removing a channel also detaches its Bundles, with no event for each Bundle. Treat `ccr_agent_deleted` as detaching them all.

For all of an event’s fields, see [Query compliance activities](https://platform.claude.com/docs/en/api/compliance/activities/list).

## IDs in events

In an event from the Claude Tag API, the actor is an `api_actor` with the `apikey_` ID of your [Enterprise Admin API key](https://platform.claude.com/docs/en/manage-claude/admin-api-keys).

Events identify a channel or workspace by an agent ID, prefixed `cagt_`. No response of the Claude Tag API holds that ID. To match it to Slack’s own IDs, find its `ccr_agent_slack_binding_created` event, if the feed recorded one.

Each `ccr_agent_proxy_` event on this page holds the Bundle’s `id` in `profile_id`, except for some [replaced secrets](https://platform.claude.com/docs/en/manage-claude/claude-tag-api/activity-feed-events#replaced-secrets). Events also hold these IDs:

| Event | IDs |
| ----- | ----- |
| `ccr_agent_created`, `ccr_agent_updated`, `ccr_agent_deleted` | The agent ID in `agent_id` |
| `ccr_agent_slack_binding_created` | The agent ID in `agent_id`, and Slack’s own IDs in `slack_team_id` and `slack_channel_id` (empty for a workspace) |
| `ccr_agent_proxy_profile_bound`, `ccr_agent_proxy_profile_unbound` | The agent ID in `scope_id` |
| `ccr_agent_proxy_credential_created`, `ccr_agent_proxy_credential_updated`, `ccr_agent_proxy_credential_deleted` | The credential’s `id` in `credential_id` |
| `ccr_agent_proxy_credential_rotated` | The credential’s `id` after the change in `credential_id`, and before it in `previous_credential_id` |
| Each `ccr_agent_proxy_rule_` event for a domain entry | The entry’s `id` in `rule_id` |
| `ccr_agent_proxy_rule_created` or `ccr_agent_proxy_rule_updated` for a credential | The credential’s `id` in `injected_credential_id` |
| `ccr_agent_proxy_rule_deleted` for a credential deleted with the API | The credential’s `id` in `cascade_trigger_credential_id` |

To match any other rule event to a credential, find the `ccr_agent_proxy_rule_created` event with the same `rule_id`, if the feed recorded one, and read its `injected_credential_id`. A domain entry’s event leaves that field unset. If a later `ccr_agent_proxy_credential_rotated` event has that ID in `previous_credential_id`, the credential’s new `id` is in that event’s `credential_id`.

## Setting changes

`ccr_agent_updated` lists which [Claude Tag settings](https://platform.claude.com/docs/en/manage-claude/claude-tag-api/setting-values#settings) changed in `updated_fields`, under the feed’s own names.

| Setting | Name in `updated_fields` |
| ----- | ----- |
| `enabled` | `slackbot_version` |
| `instructions` | `system_prompt_addendum` |
| `model` | `default_model` |
| `environment_id` | `default_environment_id` |
| `guest_policy` | `guest_policy` |
| `reply_mode` | Both `self_sleep` and `wake_level` on every change |

### The `is_virtual` name

`updated_fields` can hold `is_virtual` beside the changed settings, although it names no setting. It means that nobody had stored a setting or attached a Bundle there before your API request. It appears for the following:

* A channel that had no settings when it was set up, for example, by Claude’s first use, a person adding Claude, or the API
* A workspace in which Claude was never used, unless connecting its Enterprise Grid set it up

For `is_virtual`, these don’t count as stored settings:

* The starting model of a code channel (a channel started from another channel)
* A reply mode that a person chose in Slack, even when a read returns it

## Bundle changes

`ccr_agent_proxy_profile_updated` also lists what changed in `updated_fields`.

| Part of the Bundle | Name in `updated_fields` |
| ----- | ----- |
| Instructions | `system_prompt_addendum` |
| Repositories | `github_installation_permissions` |
| Plugins | `plugin_ids` |

The event doesn’t hold the text of the instructions.

### Repository changes

The event’s `github_access_changes` field has one item for each GitHub organization whose access changed. An item’s fields include these:

| Fields | What they hold |
| ----- | ----- |
| `repos_added`, `repos_removed` | Names of repositories that gained or lost write access |
| `repo_ids_added`, `repo_ids_removed` | GitHub IDs of those repositories |
| `repos_truncated` | `true` when a long list of write access changes was cut |
| `read_only_repo_ids_added`, `read_only_repo_ids_removed` | GitHub IDs of repositories that became or stopped being read-only |
| `read_only_repo_ids_truncated` | `true` when a long list of read-only changes was cut |

Rely on the IDs because a name can be out of date.

When a change adds or removes an [`owner/*` entry](https://platform.claude.com/docs/en/manage-claude/claude-tag-api/bundle-rules-and-limits#entry-forms), the item lists no repositories that gained or lost write access. Read `access_mode` and `previous_access_mode` instead. Their value `all` means `owner/*`.

Removed repositories appear only by ID in these cases:

* The change used the API, and your organization stores data outside the US.
* Your organization uses, might use, or couldn’t be checked for a [customer-managed encryption key](https://platform.claude.com/docs/en/manage-claude/cmek).

### Plugin changes

The event’s `plugin_ids_added` and `plugin_ids_removed` fields each list up to 100 plugins. `plugin_ids_incomplete` is `true` when the lists might leave some plugins out, as in these cases:

* A list was cut at 100 plugins.
* An entry removed from the Bundle wasn’t a valid plugin ID.
* Your organization uses a customer-managed encryption key or couldn’t be checked for one. Both lists can then be empty.

An event with no `plugin_ids_incomplete` value doesn’t name the plugins that changed.

## Credential and domain entry changes

No credential event or rule event holds a secret or the text of a path prefix or path pattern.

If your organization uses a customer-managed encryption key or couldn’t be checked for one, these events leave out details of the change. They keep their IDs, but fields such as `updated_fields`, `hosts`, and `methods` are empty, whatever the change was.

### Credential changes

`ccr_agent_proxy_credential_updated` lists what changed in `updated_fields`.

| Credential field | Name in `updated_fields` |
| ----- | ----- |
| `display_name` | `display_name` |
| `allowed_hosts` | `host_constraint` |
| `auth` | `auth` |

A change to `path_prefixes` alone records only `ccr_agent_proxy_rule_updated`.

A person can submit a credential for approval through a [setup link](https://claude.com/docs/claude-tag/admins/add-connections#send-a-setup-link-to-another-admin) in claude.ai, which also records these events:

* **Submitted:** `ccr_agent_proxy_provisioning_link_submitted`
* **Approved:** `ccr_agent_proxy_provisioning_link_enabled`
* **Rejected:** `ccr_agent_proxy_provisioning_credential_rejected`

### Replaced secrets

The event for a replaced secret depends on what replaced it:

* **A request to the Claude Tag API:** The feed records `ccr_agent_proxy_credential_updated`, and the credential keeps its `id`.
* **A person who entered a secret in claude.ai:** The feed records `ccr_agent_proxy_credential_rotated`, and the credential gets a new `id`.
* **A sign-in or automatic renewal for an `oauth2_authorization_code` credential:** The feed records `ccr_agent_proxy_credential_rotated` with no Bundle ID, and the credential keeps its `id`.
* **A sign-in for an `mcp_oauth` credential:** The feed records that one credential was created and another was deleted.

### Domain entry changes

`ccr_agent_proxy_rule_created` and `ccr_agent_proxy_rule_updated` describe a domain entry as it is after the change. To see what changed, compare the event with the previous event that has the same `rule_id`. A credential’s rule events have the same fields.

| Event field | What it holds |
| ----- | ----- |
| `hosts` | The entry’s hosts |
| `ports`, `methods` | The entry’s ports and methods (empty if it matches all of them) |
| `hosts_truncated`, `ports_truncated` | `true` when a long list was cut |
| `path_pattern_count` | The number of path patterns |
| `action` | `allow` for an allow entry, `deny` for a block entry, or `require_approval` for an entry that requires approval |

Comparing events doesn’t show an edit to the text of a path pattern or path prefix. For the current text, [read the domain entry](https://platform.claude.com/docs/en/manage-claude/claude-tag-api/domains#read) or [read the credential](https://platform.claude.com/docs/en/manage-claude/claude-tag-api/credentials#read). A [read-only credential’s paths](https://platform.claude.com/docs/en/manage-claude/claude-tag-api/credential-rules#read-only) appear only in claude.ai.