---
title: Claude Tag API rules and limits
url: https://platform.claude.com/docs/en/manage-claude/claude-tag-api/rules-and-limits
description: "Rules that apply across Claude Tag API endpoints: scopes, headers, tasks that stay in claude.ai, IDs, repeated changes, pagination, rate limits, and unrecognized values."
featureMetadata:
  status: beta
  betaHeader: experimental-claude-tag-2026-10-21
---

> **Beta:** The Claude Tag API is available to Claude Enterprise organizations only.

## Keys and scopes

The [Claude Tag API](https://platform.claude.com/docs/en/manage-claude/claude-tag-api) takes an [Enterprise Admin API key](https://platform.claude.com/docs/en/manage-claude/admin-api-keys#create-a-key-for-a-claude-enterprise-organization) with one or both of these scopes. No other scope grants access. The samples read the key from `ANTHROPIC_API_KEY`.

| Scope | Grants |
| ----- | ----- |
| `read:claude_tag` | Every `GET` endpoint |
| `write:claude_tag` | Every `POST` and `DELETE` endpoint |

The `write:claude_tag` scope doesn’t grant reads. The response to a change still holds the changed resource, even for a key with only that scope.

Your primary owner creates the key on the [API settings](https://claude.ai/admin-settings/api-access) page, at **Organization settings > API** in claude.ai. A key created in the Claude Console doesn’t work.

The key must belong to your Claude Enterprise organization as a whole. Every request acts on the key’s organization, and no request names one.

## Clients and headers

The SDK exposes the endpoints under `client.beta.organization.claude_tag` (typescript: `client.beta.organization.claudeTag`; csharp, go: `client.Beta.Organization.ClaudeTag`; java: `client.beta().organization().claudeTag()`; php: `$client->beta->organization->claudeTag`; rust: `client.beta().organization().claude_tag()`). The [`ant` CLI](https://platform.claude.com/docs/en/cli-sdks-libraries/cli/quickstart) exposes them under `ant beta:organization:claude-tag`. Both send the `anthropic-version` and `anthropic-beta` headers for you.

A cURL request carries these headers:

| Header | Value | Sent on |
| ----- | ----- | ----- |
| `x-api-key` | Your key | Every request |
| `anthropic-version` | `2026-10-21` | Every request |
| `anthropic-beta` | `experimental-claude-tag-2026-10-21` | Every request |
| `content-type` | `application/json` | A request with a JSON body |

Without the beta header, [every request returns `404`](https://platform.claude.com/docs/en/manage-claude/claude-tag-api/troubleshooting#every-request-404), as if the endpoint didn’t exist. For the values that `anthropic-version` takes, see [API versions](https://platform.claude.com/docs/en/api/versioning).

The API ignores the `anthropic-workspace-id` header, because nothing in Claude Tag belongs to a Claude Platform workspace.

## What stays in claude.ai

Claude Tag is a claude.ai product, unrelated to the Claude Console and to Claude Platform organizations, workspaces, and API usage.

The Claude Tag API manages Claude Tag in Slack. Some tasks stay in claude.ai, including these:

* Connect or disconnect a Slack workspace or [Enterprise Grid](https://platform.claude.com/docs/en/manage-claude/claude-tag-api/channel-rules#enterprise-grid)
* Change your organization’s Slack defaults (the **Slack** page in Claude Tag settings)
* Delete a [Claude Tag Bundle](https://platform.claude.com/docs/en/manage-claude/claude-tag-api/bundles)
* Manage Claude Tag spend limits
* Change a Claude Tag setting that isn’t one of the [API’s six settings](https://platform.claude.com/docs/en/manage-claude/claude-tag-api/setting-values#settings)

## IDs

`slack_channel_id` (java: `slackChannelId`; php: `slackChannelID`; csharp, go: `SlackChannelID`) and `slack_workspace_id` (java: `slackWorkspaceId`; php: `slackWorkspaceID`; csharp, go: `SlackWorkspaceID`) each have two meanings:

* **In a query parameter:** It’s Slack’s own ID.
* **In a request body or a response:** It’s the `id` that this API issues.

In a body or a response, Slack’s own IDs are always under `slack`. Slack’s API calls a workspace a team, so its workspace ID is the team ID. A Claude Platform workspace’s ID, which starts with `wrkspc_`, is unrelated.

| ID | Starts with | Appears in |
| ----- | ----- | ----- |
| This API’s channel ID | `slch_` | `id` on a channel, `slack_channel_id` in bodies and responses |
| This API’s workspace ID | `slws_` | `id` on a workspace, `slack_workspace_id` in bodies and responses |
| Bundle | `capp_` | `id` on a Bundle, `{bundle_id}` in paths |
| [Bundle target](https://platform.claude.com/docs/en/manage-claude/claude-tag-api/bundles#how) | `btgt_` | `id` on a Bundle target, `{target_id}` in paths |
| [Bundle credential](https://platform.claude.com/docs/en/manage-claude/claude-tag-api/credentials) | `apc_` | `id` on a credential, `{credential_id}` in paths |
| [Domain entry](https://platform.claude.com/docs/en/manage-claude/claude-tag-api/domains) | `apr_` | `id` on a domain entry, `{domain_id}` in paths |
| Slack’s own workspace ID | `T`, or `E` for a Grid | `slack.workspace_id`, the `slack_workspace_id` query parameter |
| Slack’s own channel ID | `C` or `G` | `slack.channel_id`, the `slack_channel_id` query parameter |

### Invalid and unknown IDs

An `id` that isn’t a valid identifier of its kind returns `400`. A valid one returns `404` in these cases:

* **Channel or workspace:** It names none of your organization’s.
* **Bundle:** It doesn’t exist or belongs to another organization. A well-formed request gets this `404` even if it has other errors.
* **Bundle target:** It belongs to another Bundle, was detached, or names a channel or workspace that isn’t [set up in Claude Tag](https://platform.claude.com/docs/en/manage-claude/claude-tag-api/channel-rules#set-up-and-ownership) anymore.
* **Credential or domain entry:** The Bundle in the path doesn’t hold it.

Slack’s own ID in a query parameter or under `slack` in a request body returns `400` in these cases:

* It starts with the wrong letter, as a `slch_` or `slws_` ID does.
* It has anything other than capital letters and digits after its first letter.
* It’s longer than 32 characters.

## Repeated and overlapping changes

No endpoint takes an `Idempotency-Key`. Repeating a request to create a Bundle creates a second Bundle. If that request times out or returns a `5xx` error, wait briefly and [list your Bundles](https://platform.claude.com/docs/en/manage-claude/claude-tag-api/bundles#list-bundles) before you resend it.

Every other change is safe to repeat:

* A repeated request leaves the resource as the first one left it. For example, attaching a Bundle again returns `200` with the existing Bundle target.
* Adding the same credential or domain entry again adds no duplicate. It returns `409` with [`credential_already_exists`](https://platform.claude.com/docs/en/manage-claude/claude-tag-api/troubleshooting#credential-already-exists) or [`domain_already_exists`](https://platform.claude.com/docs/en/manage-claude/claude-tag-api/troubleshooting#domain-already-exists).
* A request that alters nothing writes nothing, unless it sends a credential’s secret. That request always moves the credential’s `updated_at` (java, php: `updatedAt`; csharp, go: `UpdatedAt`).
* A repeated `DELETE` returns `404` because the resource is already gone. A [credential’s ID also returns `404`](https://platform.claude.com/docs/en/manage-claude/claude-tag-api/troubleshooting#credential-id-404) after a person replaces its secret in claude.ai.

When two callers change the same setting or the same [Bundle’s instructions](https://platform.claude.com/docs/en/manage-claude/claude-tag-api/bundles#instructions), the result depends on timing:

* **One after the other:** The last write wins. No request takes a precondition, so your write replaces a change made since your read.
* **While your request runs:** Your request can return a [`409` conflict error](https://platform.claude.com/docs/en/manage-claude/claude-tag-api/troubleshooting#409).

## Pagination

Every list is ordered newest first by `created_at` (java, php: `createdAt`; csharp, go: `CreatedAt`), and no other order is available.

`limit` (csharp, go: `Limit`) sets the page size. It defaults to 20, and a value outside 1–100 returns `400` on every list.

While more pages remain, a response has a cursor, which is `next_page` in the JSON. To get the rest, follow these rules:

* Pass the cursor unchanged as `page` (csharp, go: `Page`) on the next request.
* Keep the other query parameters unchanged. Changing `include_inherited` (java, php: `includeInherited`; csharp, go: `IncludeInherited`), which selects [stored or inherited values](https://platform.claude.com/docs/en/manage-claude/claude-tag-api/setting-values#stored-and-inherited), returns `400`.
* Repeat until a response has no cursor, which is `"next_page": null` in the JSON.
* Don’t stop at a short page. A page of channels can hold fewer channels than the limit, or none, and still have a cursor.
* Don’t parse, modify, or construct cursors.

The SDK’s [auto-paginating iterator](https://platform.claude.com/docs/en/api/overview#pagination) and the CLI request more pages for you, so the limit doesn’t cap the total. With cURL or the CLI’s `--format raw`, request each page yourself.

This sample pages through a workspace’s channels, using Slack’s own ID for the workspace:

<CodeGroup>
  ```bash cURL
  # First page
  curl "https://api.anthropic.com/v1/organizations/claude_tag/slack_channels?slack_workspace_id=T01ABCD2EFG" \
    -H "x-api-key: $ANTHROPIC_API_KEY" \
    -H "anthropic-version: 2026-10-21" \
    -H "anthropic-beta: experimental-claude-tag-2026-10-21"

  # Next page: set page to the previous response's next_page
  curl "https://api.anthropic.com/v1/organizations/claude_tag/slack_channels?slack_workspace_id=T01ABCD2EFG&page=page_xK9f2LqT7vNw3pRzBd8sHy" \
    -H "x-api-key: $ANTHROPIC_API_KEY" \
    -H "anthropic-version: 2026-10-21" \
    -H "anthropic-beta: experimental-claude-tag-2026-10-21"
  ```

  ```bash CLI
  ant beta:organization:claude-tag:slack-channels list \
    --slack-workspace-id T01ABCD2EFG
  ```

  ```python Python
  client = anthropic.Anthropic()

  channels = client.beta.organization.claude_tag.slack_channels.list(
      slack_workspace_id="T01ABCD2EFG"
  )

  # Automatically fetches more pages as needed.
  for channel in channels:
      print(f"{channel.id}: {channel.slack.channel_id}")
  ```

  ```typescript TypeScript
  const client = new Anthropic();

  const channels = await client.beta.organization.claudeTag.slackChannels.list({
    slack_workspace_id: "T01ABCD2EFG"
  });

  for await (const channel of channels) {
    console.log(`${channel.id}: ${channel.slack.channel_id}`);
  }
  ```

  ```csharp C#
  AnthropicClient client = new();

  var page = await client.Beta.Organization.ClaudeTag.SlackChannels.List(
      new() { SlackWorkspaceID = "T01ABCD2EFG" }
  );

  await foreach (var channel in page.Paginate())
  {
      Console.WriteLine($"{channel.ID}: {channel.Slack.ChannelID}");
  }
  ```

  ```go Go
  client := anthropic.NewClient()

  channels := client.Beta.Organization.ClaudeTag.SlackChannels.ListAutoPaging(
  	context.Background(),
  	anthropic.BetaOrganizationClaudeTagSlackChannelListParams{
  		SlackWorkspaceID: "T01ABCD2EFG",
  	},
  )

  for channels.Next() {
  	channel := channels.Current()
  	fmt.Printf("%s: %s\n", channel.ID, channel.Slack.ChannelID)
  }
  if err := channels.Err(); err != nil {
  	log.Fatal(err)
  }
  ```

  ```java Java
  import com.anthropic.models.beta.organization.claudetag.slackchannels.SlackChannelListParams;

  void main() {
      AnthropicClient client = AnthropicOkHttpClient.fromEnv();

      var params = SlackChannelListParams.builder()
          .slackWorkspaceId("T01ABCD2EFG")
          .build();
      var channels = client.beta().organization().claudeTag().slackChannels().list(params);

      for (var channel : channels.autoPager()) {
          IO.println(channel.id() + ": " + channel.slack().channelId());
      }
  }
  ```

  ```php PHP
  $client = new Client();

  $channels = $client->beta->organization->claudeTag->slackChannels->list(
      slackWorkspaceID: 'T01ABCD2EFG',
  );

  // Automatically fetches more pages as needed.
  foreach ($channels->pagingEachItem() as $channel) {
      echo "{$channel->id}: {$channel->slack->channelID}\n";
  }
  ```

  ```ruby Ruby
  client = Anthropic::Client.new

  page = client.beta.organization.claude_tag.slack_channels.list(slack_workspace_id: "T01ABCD2EFG")

  page.auto_paging_each do |channel|
    puts "#{channel.id}: #{channel.slack.channel_id}"
  end
  ```

  ```rust Rust
  // cargo add anthropic --features admin
  let client = Client::from_env()?;

  let params = SlackChannelListParams::new("T01ABCD2EFG");
  let mut channels = client
      .beta()
      .organization()
      .claude_tag()
      .slack_channels()
      .list(params)
      .auto_pager();

  // Automatically fetches more pages as needed.
  while let Some(channel) = channels.try_next().await? {
      println!("{}: {}", channel.id, channel.slack.channel_id);
  }
  ```
</CodeGroup>

With `slack_channel_id` (java: `slackChannelId`; php: `slackChannelID`; csharp, go: `SlackChannelID`) added, the list request [looks up one channel](https://platform.claude.com/docs/en/manage-claude/claude-tag-api/channel-rules#lookups) and doesn’t page. It ignores the cursor and any valid limit, and its response has no cursor.

## Rate limits

Each organization has two budgets, and all of its keys share both. They’re separate from the organization’s other Admin API limits. Each budget allows a burst, then refills at a steady rate.

| Limit | Value | At the limit |
| ----- | ----- | ----- |
| Reads (every `GET`) | Burst of 120, then 2 per second | `429 Too Many Requests` |
| Changes (every `POST` and `DELETE`) | Burst of 60, then 1 per second | `429 Too Many Requests` |

A request to set up a channel can also return `429` because of Slack’s own rate limits. After any `429`, wait for the number of seconds in the `retry-after` header and then resend the request.

Once the API checks a request against its budget, the response has these headers for that budget, whatever its status:

* `anthropic-ratelimit-requests-limit`
* `anthropic-ratelimit-requests-remaining`
* `anthropic-ratelimit-requests-reset`

A request refused before that check gets none of them, as in these cases:

* Its key, scope, or headers are wrong.
* Your organization doesn’t have the API, so [every request returns `404`](https://platform.claude.com/docs/en/manage-claude/claude-tag-api/troubleshooting#every-request-404).
* Your organization isn’t enabled for changes or has a restricted compliance configuration, so it gets an [access error](https://platform.claude.com/docs/en/manage-claude/claude-tag-api/troubleshooting#access-errors).

## Unrecognized values

These fields might gain values at any time:

* The `type` of a [guest policy](https://platform.claude.com/docs/en/manage-claude/claude-tag-api/setting-values#guest-policy) or a [reply mode](https://platform.claude.com/docs/en/manage-claude/claude-tag-api/setting-values#reply-mode)
* The `type` of a [setting’s source](https://platform.claude.com/docs/en/manage-claude/claude-tag-api/setting-values#source-types) or a Bundle target
* The `type` of a credential’s authentication or a domain entry’s action
* An error’s `error.details.error_code`

Write your code to accept an unrecognized value as a plain string instead of failing on it. For an unrecognized `error_code`, handle the response by its HTTP status.