---
title: Claude Tag Bundle rules and limits
url: https://platform.claude.com/docs/en/manage-claude/claude-tag-api/bundle-rules-and-limits
description: Rules and limits for a Bundle's attachments, instructions, repositories, and plugins, and the Bundles and organizations for which the API refuses changes.
featureMetadata:
  status: beta
  betaHeader: experimental-claude-tag-2026-10-21
---

> **Beta:** The Claude Tag API is available to Claude Enterprise organizations only.

These rules apply when you read or change [Claude Tag Bundles](https://platform.claude.com/docs/en/manage-claude/claude-tag-api/bundles). For each error code and its fix, use [Claude Tag API troubleshooting](https://platform.claude.com/docs/en/manage-claude/claude-tag-api/troubleshooting#errors).

For credentials and domain entries, this page covers only [Bundles that the API can’t change](https://platform.claude.com/docs/en/manage-claude/claude-tag-api/bundle-rules-and-limits#claude-ai-only) and [organizations with restricted changes](https://platform.claude.com/docs/en/manage-claude/claude-tag-api/bundle-rules-and-limits#restricted-organizations). For the rest, see [Claude Tag credential fields and rules](https://platform.claude.com/docs/en/manage-claude/claude-tag-api/credential-rules) and [Claude Tag domain fields and rules](https://platform.claude.com/docs/en/manage-claude/claude-tag-api/domain-rules).

## Bundle object

The Bundle object holds a Bundle’s name, description, and instructions. It doesn’t hold the access that the Bundle grants.

(See `beta_claude_tag_bundle` on `beta/organization/claude_tag/bundles` in [the API reference](https://platform.claude.com/docs/en/api/beta/organization/claude_tag/bundles#beta_claude_tag_bundle).)

## Bundle attachments

A Bundle target records one Bundle attached to one Slack channel or Slack workspace.

(See `beta_claude_tag_bundle_target` on `beta/organization/claude_tag/bundles/targets` in [the API reference](https://platform.claude.com/docs/en/api/beta/organization/claude_tag/bundles/targets#beta_claude_tag_bundle_target).)

These rules apply when you [attach a Bundle](https://platform.claude.com/docs/en/manage-claude/claude-tag-api/bundles#attach) or [detach a Bundle](https://platform.claude.com/docs/en/manage-claude/claude-tag-api/bundles#detach):

* **Target ID:** It’s opaque, and it’s never the channel’s or workspace’s own ID. The same Bundle and channel or workspace always have the same target ID, even after you detach and attach again.
* **Bundle ID:** A Bundle target doesn’t hold its Bundle’s ID, and requests for the target need both IDs.
* **Attaching again:** A Bundle is attached to a channel or workspace at most once. A repeat returns `200` with the existing Bundle target.
* **Detaching again:** A repeat returns `404`.
* **Settings:** Neither request changes the channel’s or workspace’s settings.
* **On-call setup:** Both requests return `400` for the [on-call Bundle](https://platform.claude.com/docs/en/manage-claude/claude-tag-api/bundle-rules-and-limits#on-call-bundle) and for a channel or workspace that an [on-call setup](https://claude.com/docs/claude-tag/admins/setup-oncall) manages.

This request reads one Bundle target by its ID and its Bundle’s ID:

<CodeGroup>
  ```bash cURL
  curl "https://api.anthropic.com/v1/organizations/claude_tag/bundles/capp_011CZkZjLP1cWxj5EtMmdgbq/targets/btgt_011CZkZpBv9yQd6wKhAr8MnU1CZkZwPd5fSj8tMxUr3ZcH" \
    -H "x-api-key: $ANTHROPIC_API_KEY" \
    -H "anthropic-version: 2026-10-21" \
    -H "anthropic-beta: experimental-claude-tag-2026-10-21"
  ```

  ```bash CLI
  ant beta:organization:claude-tag:bundles:targets retrieve \
    --bundle-id capp_011CZkZjLP1cWxj5EtMmdgbq \
    --target-id btgt_011CZkZpBv9yQd6wKhAr8MnU1CZkZwPd5fSj8tMxUr3ZcH
  ```

  ```python Python
  client = anthropic.Anthropic()

  target = client.beta.organization.claude_tag.bundles.targets.retrieve(
      "btgt_011CZkZpBv9yQd6wKhAr8MnU1CZkZwPd5fSj8tMxUr3ZcH",
      bundle_id="capp_011CZkZjLP1cWxj5EtMmdgbq",
  )

  print(target.type)
  ```

  ```typescript TypeScript
  const client = new Anthropic();

  const target = await client.beta.organization.claudeTag.bundles.targets.retrieve(
    "btgt_011CZkZpBv9yQd6wKhAr8MnU1CZkZwPd5fSj8tMxUr3ZcH",
    { bundle_id: "capp_011CZkZjLP1cWxj5EtMmdgbq" }
  );

  console.log(target.type);
  ```

  ```csharp C#
  AnthropicClient client = new();

  var target = await client.Beta.Organization.ClaudeTag.Bundles.Targets.Retrieve(
      "btgt_011CZkZpBv9yQd6wKhAr8MnU1CZkZwPd5fSj8tMxUr3ZcH",
      new() { BundleID = "capp_011CZkZjLP1cWxj5EtMmdgbq" }
  );

  Console.WriteLine(target.Type.Raw());
  ```

  ```go Go
  client := anthropic.NewClient()

  target, err := client.Beta.Organization.ClaudeTag.Bundles.Targets.Get(
  	context.Background(),
  	"btgt_011CZkZpBv9yQd6wKhAr8MnU1CZkZwPd5fSj8tMxUr3ZcH",
  	anthropic.BetaOrganizationClaudeTagBundleTargetGetParams{
  		BundleID: "capp_011CZkZjLP1cWxj5EtMmdgbq",
  	},
  )
  if err != nil {
  	log.Fatal(err)
  }

  fmt.Println(target.Type)
  ```

  ```java Java
  import com.anthropic.models.beta.organization.claudetag.bundles.targets.TargetRetrieveParams;

  void main() {
      AnthropicClient client = AnthropicOkHttpClient.fromEnv();

      var params = TargetRetrieveParams.builder()
          .bundleId("capp_011CZkZjLP1cWxj5EtMmdgbq")
          .build();
      var target = client.beta().organization().claudeTag().bundles().targets()
          .retrieve("btgt_011CZkZpBv9yQd6wKhAr8MnU1CZkZwPd5fSj8tMxUr3ZcH", params);

      IO.println(target.type().asString());
  }
  ```

  ```php PHP
  $client = new Client();

  $target = $client->beta->organization->claudeTag->bundles->targets->retrieve(
      targetID: 'btgt_011CZkZpBv9yQd6wKhAr8MnU1CZkZwPd5fSj8tMxUr3ZcH',
      bundleID: 'capp_011CZkZjLP1cWxj5EtMmdgbq',
  );

  echo "{$target->type}\n";
  ```

  ```ruby Ruby
  client = Anthropic::Client.new

  bundle_id = "capp_011CZkZjLP1cWxj5EtMmdgbq"
  target_id = "btgt_011CZkZpBv9yQd6wKhAr8MnU1CZkZwPd5fSj8tMxUr3ZcH"
  target = client.beta.organization.claude_tag.bundles.targets.retrieve(
    target_id,
    bundle_id: bundle_id
  )

  puts target.type
  ```

  ```rust Rust
  // cargo add anthropic --features admin
  let client = Client::from_env()?;

  let params = TargetRetrieveParams::builder()
      .bundle_id("capp_011CZkZjLP1cWxj5EtMmdgbq")
      .target_id("btgt_011CZkZpBv9yQd6wKhAr8MnU1CZkZwPd5fSj8tMxUr3ZcH")
      .build();
  let target = client
      .beta()
      .organization()
      .claude_tag()
      .bundles()
      .targets()
      .retrieve(params)
      .await?;

  println!("{}", target.kind());
  ```
</CodeGroup>

## Bundle instructions

To change a Bundle’s instructions, send `instructions` (csharp, go: `Instructions`) to [Update Bundle](https://platform.claude.com/docs/en/api/beta/organization/claude_tag/bundles/update):

| Value in the JSON body | Result |
| ----- | ----- |
| Text | Replaces the instructions with no trimming |
| An empty string or `null` | Clears the instructions |
| Left out | Changes nothing |

To clear the instructions, send an empty string, because some clients leave a `null` field out of the request.

An update returns `400` if the text:

* Is longer than 10,000 bytes (not characters) of UTF-8
* Isn’t empty but has no visible character, such as text with only white space
* Holds hidden characters, such as control characters, directional formatting characters, or runs of invisible characters

Tabs, line feeds, and carriage returns don’t count as hidden.

The API skips the checks for visible and hidden characters when the text is identical to the stored instructions.

[Running sessions](https://claude.com/docs/claude-tag/concepts/glossary#session) keep the instructions that they started with.

A Bundle’s instructions never appear in a channel’s or workspace’s settings, even when you [read what applies in a channel](https://platform.claude.com/docs/en/manage-claude/claude-tag-api/audit#read-what-applies).

A channel’s or workspace’s instructions have different [accepted values](https://platform.claude.com/docs/en/manage-claude/claude-tag-api/setting-values#accepted-values). For example, text with no visible character clears them.

## Repository entries

A Bundle’s write access list is in `repositories` (csharp, go: `Repositories`), and its read-only list is in `read_only_repositories` (java, php: `readOnlyRepositories`; csharp, go: `ReadOnlyRepositories`).

### Connected GitHub organizations

What counts as a connected GitHub organization depends on its host:

* **github.com:** The GitHub organization has Claude’s GitHub App installed and is connected in claude.ai.
* **A GitHub Enterprise host that’s set up in claude.ai:** The GitHub organization has that host’s GitHub App installed.

A personal account or a suspended installation doesn’t count. On either host, the GitHub App reaches the repositories that its installation covers.

### Repository entry forms

| Form | What it names | Lists that take it |
| ----- | ----- | ----- |
| `owner/repo` | One repository on github.com | Both |
| `owner/*` | Every repository that the GitHub App reaches in `owner` | Write access |
| `host/owner/repo`, `host/owner/*` | The same as `owner/repo` or `owner/*`, on a GitHub Enterprise host | Write access |

In these forms, `owner` is a GitHub organization, and `host` is never `github.com`. An `owner/*` entry also covers repositories that the GitHub App reaches in that GitHub organization later.

### Repository reads

[Get Bundle Repositories](https://platform.claude.com/docs/en/api/beta/organization/claude_tag/bundles/repositories/retrieve) returns both lists with no pagination. The lists follow these rules:

* A repository with write access appears only in the write access list.
* Entries use the names that GitHub has at the time of the request, so an entry changes when a repository or GitHub organization is renamed.
* Each list is sorted by Unicode code point, ignoring case.

### Repository updates

[Update Bundle Repositories](https://platform.claude.com/docs/en/api/beta/organization/claude_tag/bundles/repositories/update) takes one list or both. It removes every entry that you leave out of a list you send, including one added in claude.ai. If you keep your own copy of a list, read the current one first and merge in the entries to keep.

| Value in the JSON body | Result |
| ----- | ----- |
| A list of entries | Replaces the list, ignoring order, letter case, and repeats |
| An empty list or `null` | Clears the list |
| Left out | Changes nothing in that list |

To clear a list, send your client’s empty list:

* **Write access list:** `[]` (go: `[]string{}`; java: `List.of()`; cli: `--repository '[]'`)
* **Read-only list:** `[]` (go: `[]string{}`; java: `List.of()`; cli: `--read-only-repository '[]'`)

Clearing a list doesn’t end [access that a removal leaves](https://platform.claude.com/docs/en/manage-claude/claude-tag-api/bundle-rules-and-limits#access-that-a-removal-leaves). An update also reaches running sessions, but not immediately.

An added entry is one that a current read doesn’t return in the same list. Narrowing `acme/*` to `acme/api` adds an entry. So does sending a name that only an earlier read returned.

If the API refuses any entry, it stores nothing. Entries must follow these rules:

* Each added entry must be in a connected GitHub organization. If it names one repository, the GitHub App must reach that repository.
* The write access list can’t hold both `owner/*` and a repository of the same owner.
* The read-only list can’t name a repository that the write access list covers in the same request.
* If you send only one list, an added entry can’t cover a repository that the Bundle holds in the other list. To move a repository, send both lists.

### Access that a removal leaves

After you remove a repository from a list, Claude can keep access in these ways:

* **Both kinds of access:** A person can give a repository both write and read-only access in claude.ai. If you remove it from the write access list alone, it appears in the read-only list. To remove both kinds, send both lists without it.
* **Other Bundles:** A session can write to a repository if any of its Bundles grants write access, even when another grants only read-only access. That includes [Bundles that Claude Tag manages](https://platform.claude.com/docs/en/manage-claude/claude-tag-api/bundle-rules-and-limits#claude-tag-managed), such as a channel’s own Bundle.
* **Running sessions:** A session keeps what it already copied from the repository.
* **Unlisted access:** The Bundle keeps any [access the lists leave out](https://platform.claude.com/docs/en/manage-claude/claude-tag-api/bundle-rules-and-limits#unlisted-access).

### Access the lists leave out

A read of a Bundle’s repositories leaves out these kinds of access:

| Access | Why it matters |
| ----- | ----- |
| To a personal account’s repositories | Can be write access |
| Through a GitHub Enterprise host that uses a port other than 443 or is set up twice | Can be write access |
| To a GitHub organization that was disconnected | Can work and be listed again if the connection comes back |
| To a repository that the GitHub App stopped reaching | Can work and be listed again if the repository comes back |

This access stays in the Bundle even when you clear both lists, so change it in claude.ai. The one exception is that adding `owner/*` drops access to the repositories that the GitHub App stopped reaching in that GitHub organization.

## Renamed repositories

Your own saved copy of a list can hold a name that has changed on GitHub. The API refuses such a former name, with exceptions if something else has taken the name. [When a former name is accepted](https://platform.claude.com/docs/en/manage-claude/claude-tag-api/bundle-rules-and-limits#old-name-not-refused), it can grant access to a different repository.

The error depends on what changed:

* **A repository was renamed:** The request returns `400` with `repository_renamed`.
* **A repository was transferred to another connected GitHub organization:** The request can return the same error.
* **A GitHub organization was renamed:** Its former `owner/*` entry returns `repository_not_available`.

With `repository_renamed`, the `error.details.current_names` field maps each former name to the current one. Update your list and send it again.

### Stored names

The Bundle stores each repository’s name as of the last change to the list that holds it. That stored name affects [when a former name is accepted](https://platform.claude.com/docs/en/manage-claude/claude-tag-api/bundle-rules-and-limits#old-name-not-refused). These requests don’t update stored names:

* A request that changes nothing
* A request that only removes entries, if your organization stores data outside the US
* A request that only removes entries, if your organization uses, might use, or couldn’t be checked for a [customer-managed encryption key](https://platform.claude.com/docs/en/manage-claude/cmek) (CMEK)

### When another repository takes the name

Suppose the Bundle holds `acme/api`. That repository is renamed `acme/api-v1`, and another repository takes the name `acme/api`. The result depends on the write access list that you send:

| List you send | Result |
| ----- | ----- |
| `["acme/api"]` | Returns `repository_renamed`, with `acme/api` mapped to `acme/api-v1` |
| `["acme/api-v1"]` | Changes nothing |
| `["acme/api", "acme/api-v1"]` | Grants both repositories |

To grant only the repository that took the name, send both entries in one request. Then, send `["acme/api"]` in the next.

### When a former name is accepted

Suppose that another repository or GitHub organization took a former name, and that you’re allowed to add it. The API accepts the name in these cases:

* You also send the renamed repository’s current name.
* The list that holds the repository changed after the rename, so the Bundle stores the new name.
* The repository was renamed twice with no update to its [stored name](https://platform.claude.com/docs/en/manage-claude/claude-tag-api/bundle-rules-and-limits#stored-names) in between, and you send the middle name.
* The repository was deleted or transferred.
* The entry is `owner/*`, and another connected GitHub organization took the name.

The request then has two effects:

* It grants access to whatever took the name.
* It removes a renamed repository or GitHub organization that you left out.

## Plugin entries

A Bundle’s plugins are in `plugin_ids` (java: `pluginIds`; csharp: `PluginIds`; php: `pluginIDs`; go: `PluginIDs`).

The [Plugins API](https://platform.claude.com/docs/en/manage-claude/plugins-api) returns your organization’s plugin IDs as a paginated list. It is not available to organizations with HIPAA readiness enabled.

### Plugin reads

[Get Bundle Plugins](https://platform.claude.com/docs/en/api/beta/organization/claude_tag/bundles/plugins/retrieve) returns everything that the Bundle holds, with no pagination. It doesn’t show whether a plugin loads. The list can hold these entries, which you can send back unchanged:

* Plugins that were hidden from members after they were added
* Plugins that stopped loading because they were deleted, withheld by content scanning, or hidden with their marketplace
* Entries stored through claude.ai that aren’t plugin IDs

### Plugin updates

[Update Bundle Plugins](https://platform.claude.com/docs/en/api/beta/organization/claude_tag/bundles/plugins/update) removes every plugin that you leave out, and you can’t always add [removed plugins](https://platform.claude.com/docs/en/manage-claude/claude-tag-api/bundle-rules-and-limits#removed-plugins) back.

If you keep your own copy of the list, read the current one first and merge in the plugins added since your last request. The list can change between your requests in cases such as these:

* A person edits it in claude.ai, which [read-only mode](https://platform.claude.com/docs/en/manage-claude/claude-tag-api/read-only-mode) doesn’t prevent.
* A person connects a credential. For some services, claude.ai then adds Anthropic’s plugin for the service.

The request body accepts only `plugin_ids` (java: `pluginIds`; csharp: `PluginIds`; php: `pluginIDs`; go: `PluginIDs`), and any other field returns `400`.

| Value in the JSON body | Result |
| ----- | ----- |
| A list of IDs | Replaces the list, ignoring repeats |
| An empty list or `null` | Clears the list |
| Left out | Changes nothing |

To clear the list, send `[]` (go: `[]string{}`; java: `List.of()`; cli: `--plugin-id '[]'`).

An update can’t reorder plugins. Those that you keep stay in their existing order, and added plugins follow them in the order that you sent.

Sessions that start after an update use the new list. A session that keeps running doesn’t gain an added plugin, and it might keep a removed one.

### Conditions for adding plugins

An added plugin is one that the Bundle doesn’t already hold. The API checks only added plugins, and it stores nothing if it refuses any of them. [Organizations with restricted changes](https://platform.claude.com/docs/en/manage-claude/claude-tag-api/bundle-rules-and-limits#restricted-organizations) might be unable to add any plugin.

A request returns `400` with `plugin_not_available` unless each added plugin meets all of these conditions:

* **Owner:** Your organization owns the plugin, or Anthropic publishes it. You can’t add a member’s own plugin.
* **Marketplace:** If the plugin comes from a marketplace that Anthropic publishes, your organization hasn’t hidden that marketplace.
* **Approval:** Some plugins from Anthropic’s marketplaces also need the marketplace added or the plugin approved in claude.ai first.
* **Scanning:** [Content scanning](https://platform.claude.com/docs/en/manage-claude/plugins-api#content-scanning) doesn’t withhold the plugin.
* **Groups:** No group of members has its own [installation setting](https://platform.claude.com/docs/en/manage-claude/plugins-api#installation-settings) for the plugin.
* **Plugin setting:** No administrator has set the plugin to `not_available`.
* **Marketplace default:** If the plugin has no organization-wide setting, no administrator has set its marketplace’s default to `not_available`.
* **Skills:** Your organization hasn’t turned skills off in claude.ai. Plugins that Anthropic publishes for Claude Tag are exempt.

A plugin’s setting can also show `not_available` because nobody chose one. That doesn’t prevent you from adding the plugin.

### Removed plugins

The API can restore a removed plugin only if your organization has no [restriction on changes](https://platform.claude.com/docs/en/manage-claude/claude-tag-api/bundle-rules-and-limits#restricted-organizations). The plugin must also still meet the [conditions for adding plugins](https://platform.claude.com/docs/en/manage-claude/claude-tag-api/bundle-rules-and-limits#plugins-you-can-add).

To meet them, you might need to clear the plugin’s `not_available` settings or group settings, which can make it available to more members. Note those settings before you clear them, and restore them after the plugin is back in every Bundle.

## Bundle limits

These limits cover repositories and plugins. The rules for [Bundle instructions](https://platform.claude.com/docs/en/manage-claude/claude-tag-api/bundle-rules-and-limits#instructions) include a size limit.

### Repository limits

These limits apply only to [repository updates](https://platform.claude.com/docs/en/manage-claude/claude-tag-api/bundle-rules-and-limits#what-you-can-send) that add an entry. A request over any of them returns `400` with `repository_limit_exceeded`.

| Limit | Value |
| ----- | ----- |
| Distinct entries in a list that you add to | 1,000 |
| GitHub organizations and personal accounts in which the Bundle holds access | 32 |
| Individually named repositories with write access in one GitHub organization or personal account | 5,000 |
| Read-only repositories in one GitHub organization or personal account | 5,000 |

An `owner/*` entry counts once toward the limit of 1,000. The other limits also count [access the lists leave out](https://platform.claude.com/docs/en/manage-claude/claude-tag-api/bundle-rules-and-limits#unlisted-access).

A Bundle filled in claude.ai can hold more than 1,000 entries in a list. You can read such a list, send it back, and remove entries from it. To add an entry, bring the list down to 1,000 in the same request.

### Plugin limits

| Limit | Value | At the limit |
| ----- | ----- | ----- |
| Distinct IDs in a request that adds a plugin | 200 | A request with more returns `400` with `plugin_limit_exceeded`. |
| Plugins that a session loads across all of its Bundles | 200 | The session loads no more. |

You can still send a list longer than 200 back unchanged or shortened.

## Bundles that the API can’t change

A Bundle’s contents are its instructions, repositories, plugins, credentials, and domain entries. You can change some Bundles’ contents only in claude.ai, so ask someone [who can change a Bundle in claude.ai](https://platform.claude.com/docs/en/manage-claude/claude-tag-api/bundle-rules-and-limits#who-can-change).

### The on-call Bundle

The on-call Bundle is the one that claude.ai attaches as part of an [on-call setup](https://claude.com/docs/claude-tag/admins/setup-oncall). You can list and read it. Changing its contents returns `400` with `bundle_on_call`.

### Bundles with an unsupported attachment

The API can change a Bundle attached to channels, group direct messages, workspaces, or your Slack defaults (Claude Tag’s **Slack** page in claude.ai). A [channel rule](https://claude.com/docs/claude-tag/admins/attach-to-scope#attach-a-bundle-to-channels-by-name), which applies the Bundle to channels by name, doesn’t prevent changes either.

Most other attachments are unsupported, such as one to a project or to an Enterprise Grid as a whole. You can delete such a Bundle’s credentials, but any other change to its contents returns `400` with `bundle_attachment_not_supported`.

Most unsupported attachments have no Bundle target, so a list of the Bundle’s targets might not show them.

### Bundles that Claude Tag manages

The API doesn’t list Bundles that Claude Tag manages for itself, and requests for them return `404`. One example is a channel’s own Bundle, which Claude Tag creates for a channel and people change in claude.ai.

### Who can change a Bundle in claude.ai

Organization owners and [Claude Tag admins](https://claude.com/docs/claude-tag/concepts/glossary#claude-tag-admin) create, edit, and delete Bundles. Only an organization owner can delete a Bundle that a channel rule applies. [Channel managers](https://claude.com/docs/claude-tag/concepts/glossary#channel-manager) and on-call members can make limited changes to some Bundles.

## Organizations with restricted changes

Some Claude organizations can’t add repositories, plugins, credentials, or domain entries to a Bundle. They might be unable to add back what they remove. The response depends on your organization and on the request:

* **Replacing repositories or plugins:** Use the following table’s column for whether the request adds or only removes.
* **Adding or updating a credential or domain entry:** Use the column for a request that adds, even if the request narrows or blocks access.
* **Deleting a credential or domain entry:** These restrictions don’t prevent it, although an organization that uses CMEK can get a `403`.

If more than one row describes your Claude organization, the first one determines the response.

| Your organization | A request that adds | A request that only removes |
| ----- | ----- | ----- |
| Has a restricted compliance configuration, such as zero data retention | `403` `compliance_configuration_restricted` | The same `403`, as for every `POST` |
| Uses a [customer-managed encryption key](https://platform.claude.com/docs/en/manage-claude/cmek) (CMEK) | `403` `compliance_configuration_restricted`, `400` `cmek_operation_unsupported`, or `400` `cmek_not_ruled_out` | Can return `403` |
| Is approved for CMEK or has a setup in which Anthropic cannot rule out such a key | `400` `cmek_not_ruled_out` | Allowed |
| Stores its data outside the US | `503` on every try | Allowed |
| Is not enabled to run Claude’s sessions in the cloud | Can return `403` `remote_sessions_not_enabled` | Allowed |

A request that both adds and removes is refused whole. These checks do not apply to reads, but an organization that uses CMEK can get a `403` with no `error_code` on any request. To find out what your organization can change, ask your Anthropic account team.