---
title: Claude Tag channel and workspace rules
url: https://platform.claude.com/docs/en/manage-claude/claude-tag-api/channel-rules
description: "Rules for Slack channels and workspaces in the Claude Tag API: setup, lookups, objects, ID changes, channel removal, Enterprise Grid, and group direct messages."
featureMetadata:
  status: beta
  betaHeader: experimental-claude-tag-2026-10-21
---

> **Beta:** The Claude Tag API is available to Claude Enterprise organizations only.

## Setup and ownership

A channel or workspace is set up when Claude Tag holds a settings record for it. Only then does it have an ID in the [Claude Tag API](https://platform.claude.com/docs/en/manage-claude/claude-tag-api) and appear in the API’s lists. Slack, not this API, holds the full list of a workspace’s channels.

An organization owner connects a Slack workspace to your organization in claude.ai. While that connection is active, your organization owns the workspace and its channels. A channel or workspace that you don’t own returns the same `404` as one that doesn’t exist.

### Workspace setup

A workspace is set up when an owner connects it. When an owner connects an [Enterprise Grid](https://platform.claude.com/docs/en/manage-claude/claude-tag-api/channel-rules#enterprise-grid), up to 200 of its workspaces are set up shortly afterward.

Either of these sets up a workspace that you own but that isn’t set up:

* Claude’s first use in it
* Your first [Set Up Slack Channel](https://platform.claude.com/docs/en/api/beta/organization/claude_tag/slack_channels/create) request for a channel in it

No other endpoint sets up a workspace, and no endpoint removes one.

### Channel setup

A channel is set up in one of these ways:

* A person sets it up in claude.ai.
* Claude is first used in it, which usually happens when a person adds Claude to the channel in Slack.
* You call Set Up Slack Channel, which requires Slack’s own workspace and channel IDs.

For a channel that’s already set up, that request returns the channel and applies any settings that you send, leaving the others unchanged. It returns `200`, as a new setup does.

## Lookups by Slack ID

To find a channel’s or workspace’s ID in this API, filter a list by Slack’s own IDs:

| Request | Query parameters |
| ----- | ----- |
| [List Slack Workspaces](https://platform.claude.com/docs/en/api/beta/organization/claude_tag/slack_workspaces/list) | `slack_workspace_id` (java: `slackWorkspaceId`; php: `slackWorkspaceID`; csharp, go: `SlackWorkspaceID`) |
| [List Slack Channels](https://platform.claude.com/docs/en/api/beta/organization/claude_tag/slack_channels/list) | `slack_workspace_id` (java: `slackWorkspaceId`; php: `slackWorkspaceID`; csharp, go: `SlackWorkspaceID`) (required) and `slack_channel_id` (java: `slackChannelId`; php: `slackChannelID`; csharp, go: `SlackChannelID`) |

With every listed parameter, either request gives one of these results:

* **One item:** The channel or workspace is set up.
* **An empty list:** It isn’t set up under those IDs. A channel shared with a whole Grid might be [stored under the Grid’s ID](https://platform.claude.com/docs/en/manage-claude/claude-tag-api/channel-rules#grid-channels).
* **A `404` error:** The workspace isn’t yours or is one of the [Grid workspaces that aren’t set up](https://platform.claude.com/docs/en/manage-claude/claude-tag-api/channel-rules#grid-workspaces-not-set-up).

## Channel object

A channel object holds its IDs, its [settings and their sources](https://platform.claude.com/docs/en/manage-claude/claude-tag-api/setting-values#stored-and-inherited), and when it was set up and last changed. In its JSON, `type` is `slack_channel`, and `slack` holds Slack’s own `workspace_id` and `channel_id`.

(See `beta_claude_tag_slack_channel` on `beta/organization/claude_tag/slack_channels` in [the API reference](https://platform.claude.com/docs/en/api/beta/organization/claude_tag/slack_channels#beta_claude_tag_slack_channel).)

[Get Slack Channel](https://platform.claude.com/docs/en/api/beta/organization/claude_tag/slack_channels/retrieve) takes the `slch_` ID from a lookup. Without `include_inherited` (java, php: `includeInherited`; csharp, go: `IncludeInherited`), it returns stored values, so an inherited setting is `null` in the JSON. To learn whether Claude is on, [read what applies in a channel](https://platform.claude.com/docs/en/manage-claude/claude-tag-api/audit#read-what-applies).

This request reads a channel’s stored values with the [Enterprise Admin API key](https://platform.claude.com/docs/en/manage-claude/claude-tag-api#prerequisites) in `ANTHROPIC_API_KEY`:

<CodeGroup>
  ```bash cURL
  curl "https://api.anthropic.com/v1/organizations/claude_tag/slack_channels/slch_011CZkZmRt4vNq8sHbYw2KdX" \
    -H "x-api-key: $ANTHROPIC_API_KEY" \
    -H "anthropic-version: 2026-10-21" \
    -H "anthropic-beta: experimental-claude-tag-2026-10-21"
  ```

  ```bash CLI
  ant beta:organization:claude-tag:slack-channels retrieve \
    --id slch_011CZkZmRt4vNq8sHbYw2KdX
  ```

  ```python Python
  client = anthropic.Anthropic()

  channel = client.beta.organization.claude_tag.slack_channels.retrieve(
      "slch_011CZkZmRt4vNq8sHbYw2KdX"
  )

  print(channel.settings.enabled)
  ```

  ```typescript TypeScript
  const client = new Anthropic();

  const channel = await client.beta.organization.claudeTag.slackChannels.retrieve(
    "slch_011CZkZmRt4vNq8sHbYw2KdX"
  );

  console.log(channel.settings.enabled);
  ```

  ```csharp C#
  AnthropicClient client = new();

  var channel = await client.Beta.Organization.ClaudeTag.SlackChannels.Retrieve(
      "slch_011CZkZmRt4vNq8sHbYw2KdX"
  );

  Console.WriteLine(channel.Settings.Enabled);
  ```

  ```go Go
  client := anthropic.NewClient()

  channel, err := client.Beta.Organization.ClaudeTag.SlackChannels.Get(
  	context.Background(),
  	"slch_011CZkZmRt4vNq8sHbYw2KdX",
  	anthropic.BetaOrganizationClaudeTagSlackChannelGetParams{},
  )
  if err != nil {
  	log.Fatal(err)
  }

  fmt.Println(channel.Settings.Enabled)
  ```

  ```java Java
  AnthropicClient client = AnthropicOkHttpClient.fromEnv();

  var channel = client.beta().organization().claudeTag().slackChannels()
      .retrieve("slch_011CZkZmRt4vNq8sHbYw2KdX");

  IO.println(channel.settings().enabled().orElse(null));
  ```

  ```php PHP
  $client = new Client();

  $channel = $client->beta->organization->claudeTag->slackChannels->retrieve(
      id: 'slch_011CZkZmRt4vNq8sHbYw2KdX',
  );

  echo json_encode($channel->settings->enabled) . "\n";
  ```

  ```ruby Ruby
  client = Anthropic::Client.new

  channel_id = "slch_011CZkZmRt4vNq8sHbYw2KdX"
  channel = client.beta.organization.claude_tag.slack_channels.retrieve(channel_id)

  puts channel.settings.enabled
  ```

  ```rust Rust
  // cargo add anthropic --features admin
  let client = Client::from_env()?;

  let channel = client
      .beta()
      .organization()
      .claude_tag()
      .slack_channels()
      .retrieve("slch_011CZkZmRt4vNq8sHbYw2KdX")
      .await?;

  match channel.settings.enabled {
      Some(enabled) => println!("{enabled}"),
      None => println!("not set"),
  }
  ```
</CodeGroup>

### When `updated_at` moves

A channel’s `updated_at` (java, php: `updatedAt`; csharp, go: `UpdatedAt`) moves when a setting changes through this API, in claude.ai, or in Slack. It can also move for a change that no response shows. Treat a later value as a reason to read the channel again, not as proof that a setting changed.

Two changes can leave it unchanged:

* **Bundle attachment:** Attaching or detaching a [Claude Tag Bundle](https://platform.claude.com/docs/en/manage-claude/claude-tag-api/bundles) doesn’t move it by itself. To track attachments, [see where a Bundle is attached](https://platform.claude.com/docs/en/manage-claude/claude-tag-api/audit#bundle-attachments).
* **Reply mode:** It might not move when a person changes the [reply mode](https://platform.claude.com/docs/en/manage-claude/claude-tag-api/setting-values#reply-mode) of a channel shared across workspaces of an Enterprise Grid.

## Workspace object

A workspace object has the same fields as a channel object. In its JSON, `type` is `slack_workspace`, and `slack` holds only `workspace_id`.

(See `beta_claude_tag_slack_workspace` on `beta/organization/claude_tag/slack_workspaces` in [the API reference](https://platform.claude.com/docs/en/api/beta/organization/claude_tag/slack_workspaces#beta_claude_tag_slack_workspace).)

[Get Slack Workspace](https://platform.claude.com/docs/en/api/beta/organization/claude_tag/slack_workspaces/retrieve) takes the `slws_` ID from a lookup:

<CodeGroup>
  ```bash cURL
  curl "https://api.anthropic.com/v1/organizations/claude_tag/slack_workspaces/slws_011CZkZnWa7xPc3uJfZe5LgT" \
    -H "x-api-key: $ANTHROPIC_API_KEY" \
    -H "anthropic-version: 2026-10-21" \
    -H "anthropic-beta: experimental-claude-tag-2026-10-21"
  ```

  ```bash CLI
  ant beta:organization:claude-tag:slack-workspaces retrieve \
    --id slws_011CZkZnWa7xPc3uJfZe5LgT
  ```

  ```python Python
  client = anthropic.Anthropic()

  workspace = client.beta.organization.claude_tag.slack_workspaces.retrieve(
      "slws_011CZkZnWa7xPc3uJfZe5LgT"
  )

  print(workspace.settings.instructions)
  ```

  ```typescript TypeScript
  const client = new Anthropic();

  const workspace = await client.beta.organization.claudeTag.slackWorkspaces.retrieve(
    "slws_011CZkZnWa7xPc3uJfZe5LgT"
  );

  console.log(workspace.settings.instructions);
  ```

  ```csharp C#
  AnthropicClient client = new();

  var workspace = await client.Beta.Organization.ClaudeTag.SlackWorkspaces.Retrieve(
      "slws_011CZkZnWa7xPc3uJfZe5LgT"
  );

  Console.WriteLine(workspace.Settings.Instructions);
  ```

  ```go Go
  client := anthropic.NewClient()

  workspace, err := client.Beta.Organization.ClaudeTag.SlackWorkspaces.Get(
  	context.Background(),
  	"slws_011CZkZnWa7xPc3uJfZe5LgT",
  	anthropic.BetaOrganizationClaudeTagSlackWorkspaceGetParams{},
  )
  if err != nil {
  	log.Fatal(err)
  }

  fmt.Println(workspace.Settings.Instructions)
  ```

  ```java Java
  AnthropicClient client = AnthropicOkHttpClient.fromEnv();

  var workspace = client.beta().organization().claudeTag().slackWorkspaces()
      .retrieve("slws_011CZkZnWa7xPc3uJfZe5LgT");

  IO.println(workspace.settings().instructions().orElse(null));
  ```

  ```php PHP
  $client = new Client();

  $workspace = $client->beta->organization->claudeTag->slackWorkspaces->retrieve(
      id: 'slws_011CZkZnWa7xPc3uJfZe5LgT',
  );

  echo "{$workspace->settings->instructions}\n";
  ```

  ```ruby Ruby
  client = Anthropic::Client.new

  workspace_id = "slws_011CZkZnWa7xPc3uJfZe5LgT"
  workspace = client.beta.organization.claude_tag.slack_workspaces.retrieve(workspace_id)

  puts workspace.settings.instructions
  ```

  ```rust Rust
  let client = Client::from_env()?;

  let workspace = client
      .beta()
      .organization()
      .claude_tag()
      .slack_workspaces()
      .retrieve("slws_011CZkZnWa7xPc3uJfZe5LgT")
      .await?;

  println!(
      "{}",
      workspace.settings.instructions.as_deref().unwrap_or("none")
  );
  ```
</CodeGroup>

## When an ID changes

Only two events change a `slch_` or `slws_` ID, and the old one then returns `404`:

* **Removal:** The channel or workspace is removed and set up again.
* **Replacement:** Someone sets a channel up again in claude.ai while [read-only mode](https://platform.claude.com/docs/en/manage-claude/claude-tag-api/read-only-mode) is off, which can replace its record.

Only a channel that meets both of these conditions can be replaced:

* **Set up with no settings:** For example, it was set up by Claude’s first use, by adding Claude in Slack, or by a request with no settings.
* **Nothing stored since:** Nobody has since stored a setting on it or attached a Bundle to it. The model that a [code channel](https://platform.claude.com/docs/en/manage-claude/claude-tag-api/setting-values#code-channels) starts with doesn’t count as stored. Neither does a reply mode that a person chose in Slack, even when a read returns it.

Key your records by Slack’s own IDs so that you can look a channel up again. To check an old ID, see [A stored channel or workspace ID returns `404`](https://platform.claude.com/docs/en/manage-claude/claude-tag-api/troubleshooting#stored-id-404) in Claude Tag API troubleshooting.

## Channel removal rules

A request to [remove a channel from Claude Tag](https://platform.claude.com/docs/en/manage-claude/claude-tag-api/remove-a-channel) usually needs Claude off. An organization with a [restricted compliance configuration](https://platform.claude.com/docs/en/manage-claude/claude-tag-api/troubleshooting#compliance-configuration-restricted), such as zero data retention, can’t turn Claude off through the API. Its request removes the channel even while Claude is on.

A request removes nothing in these cases:

| Case | Result | What to do |
| ----- | ----- | ----- |
| The channel is a [group direct message](https://platform.claude.com/docs/en/manage-claude/claude-tag-api/channel-rules#group-direct-messages). | `400` with no `error_code` | Skip it. |
| The channel has certain settings that an organization owner manages in claude.ai, such as a [restricted runner pool](https://platform.claude.com/docs/en/manage-claude/claude-tag-api/setting-values#restricted-pools). | `400` with no `error_code` | Ask an organization owner to remove the channel in claude.ai. |
| Claude is on by the channel’s own setting or an inherited one. | `400` with `slack_channel_enabled` | Turn Claude off on the channel itself, not its workspace. |
| The API can’t read the settings that it needs to check whether Claude is on. | `503` | Send the request again. |

Both `400` cases with no `error_code` apply to every organization, whether Claude is on or off.

A channel’s plugins, skills, and channel managers don’t stop a removal. See [what a removal deletes](https://platform.claude.com/docs/en/manage-claude/claude-tag-api/remove-a-channel#after-removal).

### Channel reset

To reset a channel but keep its sessions and memory, [clear each setting](https://platform.claude.com/docs/en/manage-claude/claude-tag-api/settings#clear-a-setting) except a [reply mode](https://platform.claude.com/docs/en/manage-claude/claude-tag-api/setting-values#reply-mode), which you can’t clear. If the request returns `runner_pool_restricted`, resend it without the environment setting. After a reset, the channel inherits whether Claude is on. To also remove its own Bundle attachments, [detach each Bundle](https://platform.claude.com/docs/en/manage-claude/claude-tag-api/bundles#detach).

## Enterprise Grid

A Slack Enterprise Grid groups several workspaces under one company. The Grid itself isn’t a resource of this API and has no ID in it.

While your organization has an active connection to a Grid, it also owns every workspace in the Grid that no other organization has connected. Once such a workspace is set up, the API treats it like any other.

### Workspaces that aren’t set up

Until it’s set up, a workspace that you own only through a Grid returns `404` when you:

* Filter List Slack Workspaces by [Slack’s own ID](https://platform.claude.com/docs/en/manage-claude/claude-tag-api/rules-and-limits#ids) for it
* List its channels
* Look up a channel in it that isn’t set up

You can still set up a channel in that workspace. Doing so also sets the workspace up with no settings.

### Channels stored under the Grid’s ID

A channel shared with a whole Grid can be stored under the Grid’s own Slack ID instead of a workspace’s ID. A Grid’s ID is its [Slack org ID](https://slack.com/help/articles/221769328-Locate-your-Slack-URL-or-ID), which starts with `E`. It’s the `slack.workspace_id` (java: `slack.workspaceId`; php: `slack.workspaceID`; csharp, go: `Slack.WorkspaceID`) of such a channel. To get those channels, call [List Slack Channels](https://platform.claude.com/docs/en/api/beta/organization/claude_tag/slack_channels/list) with the Grid’s ID as `slack_workspace_id` (java: `slackWorkspaceId`; php: `slackWorkspaceID`; csharp, go: `SlackWorkspaceID`).

### Settings stored on a Grid

A channel stored under the Grid’s ID inherits any settings that an owner stored on the Grid itself. A [setting’s source](https://platform.claude.com/docs/en/manage-claude/claude-tag-api/setting-values#sources) names them as a `slack_workspace`, but Get Slack Workspace returns `404` for that source’s ID. Look in claude.ai for those settings.

## Group direct messages

A group direct message’s Slack ID has the same form as a channel’s. Claude’s use in one sets it up like a channel: it has an ID, is listed, and can be read. No field marks it as a group direct message, but a rejected change’s error message does.

| Request | Result |
| ----- | ----- |
| Send a setup request for one that isn’t set up | `400` |
| Send a setup request with no settings object for one that’s already set up | `200`, as for a read |
| Send settings in a setup request or an update | `400` |
| Attach a Bundle | `400` |
| Detach a Bundle that a person attached | Allowed |
| Remove it | `400` |