---
title: Claude Tag credential fields and rules
url: https://platform.claude.com/docs/en/manage-claude/claude-tag-api/credential-rules
description: Endpoints, fields, and types for a Bundle's credentials, with limits and the rules for hosts, paths, updates, and read-only credentials.
featureMetadata:
  status: beta
  betaHeader: experimental-claude-tag-2026-10-21
---

> **Beta:** The Claude Tag API is available to Claude Enterprise organizations only.

These fields and rules apply when you [manage a Claude Tag Bundle’s credentials](https://platform.claude.com/docs/en/manage-claude/claude-tag-api/credentials). For each error code and its fix, use [Claude Tag API troubleshooting](https://platform.claude.com/docs/en/manage-claude/claude-tag-api/troubleshooting#credential-errors).

## Credential endpoints

Each URL starts with `https://api.anthropic.com/v1/organizations/claude_tag/bundles/{bundle_id}`. Send an [Enterprise Admin API key](https://platform.claude.com/docs/en/manage-claude/claude-tag-api/rules-and-limits#scopes) and the [Claude Tag API headers](https://platform.claude.com/docs/en/manage-claude/claude-tag-api/rules-and-limits#clients-and-headers).

| Request | What it does |
| ----- | ----- |
| `POST /credentials` | Adds a credential and returns it |
| `GET /credentials` | Returns the Bundle’s credentials as a [paginated list](https://platform.claude.com/docs/en/manage-claude/claude-tag-api/rules-and-limits#pagination) |
| `GET /credentials/{credential_id}` | Returns one credential |
| `POST /credentials/{credential_id}` | Updates a credential and returns it |
| `DELETE /credentials/{credential_id}` | Deletes a credential and returns its ID in `bundle_credential_id` (java: `bundleCredentialId`; php: `bundleCredentialID`; csharp, go: `BundleCredentialID`) |

## Credential fields

A request that adds a credential takes these fields. If the API refuses any field, it stores nothing.

| Field | Type | Description |
| ----- | ----- | ----- |
| `display_name` (java, php: `displayName`; csharp, go: `DisplayName`) | String | Required. A name on one line. It can’t be blank or contain `sk-ant-`. |
| `allowed_hosts` (java, php: `allowedHosts`; csharp, go: `AllowedHosts`) | List of strings | Required. The [hosts that get the credential](https://platform.claude.com/docs/en/manage-claude/claude-tag-api/credential-rules#hosts-and-paths). |
| `path_prefixes` (java, php: `pathPrefixes`; csharp, go: `PathPrefixes`) | List of strings | Optional. The paths that get the credential. Defaults to every path. |
| `auth` (csharp, go: `Auth`) | Object | Required. The secret and settings for one of the [credential types](https://platform.claude.com/docs/en/manage-claude/claude-tag-api/credential-rules#types). |

A credential in a response holds the same fields, but its `auth` (csharp, go: `Auth`) leaves out each field that this page marks as secret. It also holds these fields:

| Field | Type | Description |
| ----- | ----- | ----- |
| `type` (csharp, go: `Type`; java: `_type()`) | String | Always `bundle_credential`. |
| `id` (csharp, go: `ID`) | String | The credential’s ID, which starts with `apc_`. |
| `bundle_id` (java: `bundleId`; php: `bundleID`; csharp, go: `BundleID`) | String | The Bundle’s ID. |
| `read_only` (java, php: `readOnly`; csharp, go: `ReadOnly`) | Boolean | `true` for a [read-only credential](https://platform.claude.com/docs/en/manage-claude/claude-tag-api/credential-rules#read-only). |
| `last_used_at` (java, php: `lastUsedAt`; csharp, go: `LastUsedAt`) | RFC 3339 timestamp | When the credential was last used. It’s `null` (python, rust: `None`; ruby: `nil`; java: `Optional.empty()`; go: `time.Time{}`) before the first use and can lag behind the latest one. |
| `created_at` (java, php: `createdAt`; csharp, go: `CreatedAt`), `updated_at` (java, php: `updatedAt`; csharp, go: `UpdatedAt`) | RFC 3339 timestamp | When the credential was added and last changed. |

## Credential types

The API can add, update, and delete four types of credentials. Set `auth.type` to the type’s name, and put the type’s fields beside it in `auth` (csharp, go: `Auth`).

When Claude’s request matches one of these credentials, Claude Tag removes any `Authorization` header that Claude sent, even if the credential uses another header.

### `bearer`

A `bearer` credential adds HTTP headers to Claude’s request, replacing any with the same name. Its `headers` (csharp, go: `Headers`) field is a list of objects with these fields:

| Field | Description |
| ----- | ----- |
| `name` (csharp, go: `Name`) | Required. The header’s name, such as `Authorization`. |
| `value` (csharp, go: `Value`) | Required, secret. The header’s whole value, including any scheme, such as `Bearer YOUR_TOKEN`. It can’t start or end with a space. |

The API ignores case in names, and a credential can’t repeat one. It also can’t set these headers:

* `Connection`
* `Content-Length`
* `Host`
* `Keep-Alive`
* `TE`
* `Trailer`
* `Transfer-Encoding`
* `Upgrade`
* Any header that starts with `Proxy-`

For a sample, see [Add a credential](https://platform.claude.com/docs/en/manage-claude/claude-tag-api/credentials#add).

### `basic`

A `basic` credential sends a username and password with HTTP Basic authentication.

| Field | Description |
| ----- | ----- |
| `username` (csharp, go: `Username`) | Required, secret. Some services take their API key here. |
| `password` (csharp, go: `Password`) | Required, secret. It can be an empty string. |

### `gcp_service_account_key`

With a `gcp_service_account_key` credential, Claude Tag gets an access token from Google and adds it to Claude’s request. In `allowed_hosts` (java, php: `allowedHosts`; csharp, go: `AllowedHosts`), list the hosts of the Google APIs that Claude calls. You don’t need to list Google’s token host.

| Field | Description |
| ----- | ----- |
| `key` (csharp, go: `Key`) | Required, secret. The text of a Google Cloud service account’s JSON key file as a string. |
| `scope` (csharp, go: `Scope`) | Required. One or more OAuth scopes, separated by spaces. |
| `subject` (csharp, go: `Subject`) | Optional. The email address of a Google Workspace user to act as. Without it, Claude acts as the service account. |

To use `subject` (csharp, go: `Subject`), the service account needs domain-wide delegation, which a Google Workspace administrator grants.

This request adds a service account key from the file `service-account-key.json`:

<CodeGroup>
  ```bash cURL
  # Requires jq, which turns the key file into a JSON string
  curl -X POST "https://api.anthropic.com/v1/organizations/claude_tag/bundles/capp_011CZkZjLP1cWxj5EtMmdgbq/credentials" \
    -H "content-type: application/json" \
    -H "x-api-key: $ANTHROPIC_API_KEY" \
    -H "anthropic-version: 2026-10-21" \
    -H "anthropic-beta: experimental-claude-tag-2026-10-21" \
    -d @- <<EOF
  {
    "display_name": "Cloud Storage reports",
    "allowed_hosts": ["storage.googleapis.com"],
    "auth": {
      "type": "gcp_service_account_key",
      "key": $(jq -Rs . service-account-key.json),
      "scope": "https://www.googleapis.com/auth/devstorage.read_only"
    }
  }
  EOF
  ```

  ```bash CLI
  ant beta:organization:claude-tag:bundles:credentials create \
    --bundle-id capp_011CZkZjLP1cWxj5EtMmdgbq <<'YAML'
  display_name: Cloud Storage reports
  allowed_hosts: [storage.googleapis.com]
  auth:
    type: gcp_service_account_key
    key: "@./service-account-key.json"
    scope: https://www.googleapis.com/auth/devstorage.read_only
  YAML
  ```

  ```python Python
  from pathlib import Path
  # ...

  client = anthropic.Anthropic()

  credential = client.beta.organization.claude_tag.bundles.credentials.create(
      "capp_011CZkZjLP1cWxj5EtMmdgbq",
      display_name="Cloud Storage reports",
      allowed_hosts=["storage.googleapis.com"],
      auth={
          "type": "gcp_service_account_key",
          "key": Path("service-account-key.json").read_text(),
          "scope": "https://www.googleapis.com/auth/devstorage.read_only",
      },
  )

  print(credential.id)
  ```

  ```typescript TypeScript
  import { readFile } from "node:fs/promises";

  const client = new Anthropic();

  const credential = await client.beta.organization.claudeTag.bundles.credentials.create(
    "capp_011CZkZjLP1cWxj5EtMmdgbq",
    {
      display_name: "Cloud Storage reports",
      allowed_hosts: ["storage.googleapis.com"],
      auth: {
        type: "gcp_service_account_key",
        key: await readFile("service-account-key.json", "utf8"),
        scope: "https://www.googleapis.com/auth/devstorage.read_only"
      }
    }
  );

  console.log(credential.id);
  ```

  ```csharp C#
  using Anthropic.Models.Beta.Organization.ClaudeTag.Bundles.Credentials;

  AnthropicClient client = new();

  var credential = await client.Beta.Organization.ClaudeTag.Bundles.Credentials.Create(
      "capp_011CZkZjLP1cWxj5EtMmdgbq",
      new()
      {
          DisplayName = "Cloud Storage reports",
          AllowedHosts = ["storage.googleapis.com"],
          Auth = new BetaClaudeTagBundleCredentialGcpServiceAccountKeyAuthParam
          {
              Key = await File.ReadAllTextAsync("service-account-key.json"),
              Scope = "https://www.googleapis.com/auth/devstorage.read_only",
          },
      }
  );

  Console.WriteLine(credential.ID);
  ```

  ```go Go
  client := anthropic.NewClient()

  key, err := os.ReadFile("service-account-key.json")
  if err != nil {
  	log.Fatal(err)
  }

  credential, err := client.Beta.Organization.ClaudeTag.Bundles.Credentials.New(
  	context.Background(),
  	"capp_011CZkZjLP1cWxj5EtMmdgbq",
  	anthropic.BetaOrganizationClaudeTagBundleCredentialNewParams{
  		DisplayName:  "Cloud Storage reports",
  		AllowedHosts: []string{"storage.googleapis.com"},
  		Auth: anthropic.BetaClaudeTagBundleCredentialAuthParamUnion{
  			OfGCPServiceAccountKey: &anthropic.BetaClaudeTagBundleCredentialGCPServiceAccountKeyAuthParam{
  				Key:   string(key),
  				Scope: "https://www.googleapis.com/auth/devstorage.read_only",
  			},
  		},
  	},
  )
  if err != nil {
  	log.Fatal(err)
  }

  fmt.Println(credential.ID)
  ```

  ```java Java
  import com.anthropic.models.beta.organization.claudetag.bundles.credentials.BetaClaudeTagBundleCredentialGcpServiceAccountKeyAuthParam;
  import com.anthropic.models.beta.organization.claudetag.bundles.credentials.CredentialCreateParams;

  void main() throws IOException {
      AnthropicClient client = AnthropicOkHttpClient.fromEnv();

      var auth = BetaClaudeTagBundleCredentialGcpServiceAccountKeyAuthParam.builder()
          .key(Files.readString(Path.of("service-account-key.json")))
          .scope("https://www.googleapis.com/auth/devstorage.read_only")
          .build();
      var params = CredentialCreateParams.builder()
          .displayName("Cloud Storage reports")
          .addAllowedHost("storage.googleapis.com")
          .auth(auth)
          .build();
      var credential = client.beta().organization().claudeTag().bundles().credentials()
          .create("capp_011CZkZjLP1cWxj5EtMmdgbq", params);

      IO.println(credential.id());
  }
  ```

  ```php PHP
  $client = new Client();

  $key = file_get_contents('service-account-key.json')
      ?: throw new \RuntimeException('Could not read the key file');

  $credential = $client->beta->organization->claudeTag->bundles->credentials->create(
      bundleID: 'capp_011CZkZjLP1cWxj5EtMmdgbq',
      displayName: 'Cloud Storage reports',
      allowedHosts: ['storage.googleapis.com'],
      auth: [
          'type' => 'gcp_service_account_key',
          'key' => $key,
          'scope' => 'https://www.googleapis.com/auth/devstorage.read_only',
      ],
  );

  echo "{$credential->id}\n";
  ```

  ```ruby Ruby
  client = Anthropic::Client.new

  bundle_id = "capp_011CZkZjLP1cWxj5EtMmdgbq"
  credential = client.beta.organization.claude_tag.bundles.credentials.create(
    bundle_id,
    display_name: "Cloud Storage reports",
    allowed_hosts: ["storage.googleapis.com"],
    auth: {
      type: :gcp_service_account_key,
      key: File.read("service-account-key.json"),
      scope: "https://www.googleapis.com/auth/devstorage.read_only"
    }
  )

  puts credential.id
  ```

  ```rust Rust
  use anthropic::{
      Client,
      types::beta::organization::claude_tag::bundles::credentials::{
          BetaClaudeTagBundleCredentialGcpServiceAccountKeyAuthParam, CredentialCreateParams,
      },
  };

  #[tokio::main]
  async fn main() -> anthropic::Result<()> {
      // cargo add anthropic --features admin
      let client = Client::from_env()?;

      let key = tokio::fs::read_to_string("service-account-key.json").await?;
      let auth = BetaClaudeTagBundleCredentialGcpServiceAccountKeyAuthParam::builder()
          .key(key)
          .scope("https://www.googleapis.com/auth/devstorage.read_only")
          .build();
      let params = CredentialCreateParams::builder()
          .bundle_id("capp_011CZkZjLP1cWxj5EtMmdgbq")
          .display_name("Cloud Storage reports")
          .allowed_hosts(["storage.googleapis.com"])
          .auth(auth)
          .build();
      let credential = client
          .beta()
          .organization()
          .claude_tag()
          .bundles()
          .credentials()
          .create(params)
          .await?;

      println!("{}", credential.id);
      Ok(())
  }
  ```
</CodeGroup>

### `oauth2_jwt_bearer`

With an `oauth2_jwt_bearer` credential, Claude Tag signs a JSON Web Token (JWT) with RS256 and exchanges it for an access token, as [RFC 7523](https://www.rfc-editor.org/rfc/rfc7523) describes. It adds that token in the `Authorization` header.

| Field | Description |
| ----- | ----- |
| `private_key` (java, php: `privateKey`; csharp, go: `PrivateKey`) | Required, secret. An unencrypted RSA private key in PEM format. |
| `token_endpoint` (java, php: `tokenEndpoint`; csharp, go: `TokenEndpoint`) | Required. The HTTPS URL that exchanges the JWT. It can’t have an IP address, username, query, or fragment. |
| `issuer` (csharp, go: `Issuer`) | Required. The JWT’s `iss` claim. |
| `audience` (csharp, go: `Audience`) | Required. The JWT’s `aud` claim. |
| `subject` (csharp, go: `Subject`) | Optional. The JWT’s `sub` claim. |
| `scope` (csharp, go: `Scope`) | Optional. The JWT’s `scope` claim. |
| `jwt_lifetime_seconds` (java, php: `jwtLifetimeSeconds`; csharp: `JwtLifetimeSeconds`; go: `JWTLifetimeSeconds`) | Optional. How long the JWT is valid, as an integer. Defaults to 300. |

These rules apply to the exchange:

* **Hosts:** `allowed_hosts` (java, php: `allowedHosts`; csharp, go: `AllowedHosts`) doesn’t need the token endpoint’s host, because Claude Tag sends that request, not Claude.
* **Scope:** `scope` (csharp, go: `Scope`) is sent only in the JWT. If the service doesn’t read it there, the access token can have more or less access than you asked for.
* **Instance URL:** If the token response has an `instance_url`, as Salesforce’s does, the access token goes only to that URL’s host. List that host in `allowed_hosts` (java, php: `allowedHosts`; csharp, go: `AllowedHosts`), or no request gets the token.

This request adds a JWT bearer credential with the key from the file `private-key.pem`:

<CodeGroup>
  ```bash cURL
  # Requires jq, which turns the key file into a JSON string
  curl -X POST "https://api.anthropic.com/v1/organizations/claude_tag/bundles/capp_011CZkZjLP1cWxj5EtMmdgbq/credentials" \
    -H "content-type: application/json" \
    -H "x-api-key: $ANTHROPIC_API_KEY" \
    -H "anthropic-version: 2026-10-21" \
    -H "anthropic-beta: experimental-claude-tag-2026-10-21" \
    -d @- <<EOF
  {
    "display_name": "Customer records",
    "allowed_hosts": ["crm.example.com"],
    "auth": {
      "type": "oauth2_jwt_bearer",
      "private_key": $(jq -Rs . private-key.pem),
      "token_endpoint": "https://login.example.com/oauth2/token",
      "issuer": "crm-client",
      "audience": "https://login.example.com"
    }
  }
  EOF
  ```

  ```bash CLI
  ant beta:organization:claude-tag:bundles:credentials create \
    --bundle-id capp_011CZkZjLP1cWxj5EtMmdgbq <<'YAML'
  display_name: Customer records
  allowed_hosts: [crm.example.com]
  auth:
    type: oauth2_jwt_bearer
    private_key: "@./private-key.pem"
    token_endpoint: https://login.example.com/oauth2/token
    issuer: crm-client
    audience: https://login.example.com
  YAML
  ```

  ```python Python
  from pathlib import Path
  # ...

  client = anthropic.Anthropic()

  credential = client.beta.organization.claude_tag.bundles.credentials.create(
      "capp_011CZkZjLP1cWxj5EtMmdgbq",
      display_name="Customer records",
      allowed_hosts=["crm.example.com"],
      auth={
          "type": "oauth2_jwt_bearer",
          "private_key": Path("private-key.pem").read_text(),
          "token_endpoint": "https://login.example.com/oauth2/token",
          "issuer": "crm-client",
          "audience": "https://login.example.com",
      },
  )

  print(credential.id)
  ```

  ```typescript TypeScript
  import { readFile } from "node:fs/promises";

  const client = new Anthropic();

  const credential = await client.beta.organization.claudeTag.bundles.credentials.create(
    "capp_011CZkZjLP1cWxj5EtMmdgbq",
    {
      display_name: "Customer records",
      allowed_hosts: ["crm.example.com"],
      auth: {
        type: "oauth2_jwt_bearer",
        private_key: await readFile("private-key.pem", "utf8"),
        token_endpoint: "https://login.example.com/oauth2/token",
        issuer: "crm-client",
        audience: "https://login.example.com"
      }
    }
  );

  console.log(credential.id);
  ```

  ```csharp C#
  using Anthropic.Models.Beta.Organization.ClaudeTag.Bundles.Credentials;

  AnthropicClient client = new();

  var credential = await client.Beta.Organization.ClaudeTag.Bundles.Credentials.Create(
      "capp_011CZkZjLP1cWxj5EtMmdgbq",
      new()
      {
          DisplayName = "Customer records",
          AllowedHosts = ["crm.example.com"],
          Auth = new BetaClaudeTagBundleCredentialOAuth2JwtBearerAuthParam
          {
              PrivateKey = await File.ReadAllTextAsync("private-key.pem"),
              TokenEndpoint = "https://login.example.com/oauth2/token",
              Issuer = "crm-client",
              Audience = "https://login.example.com",
          },
      }
  );

  Console.WriteLine(credential.ID);
  ```

  ```go Go
  client := anthropic.NewClient()

  privateKey, err := os.ReadFile("private-key.pem")
  if err != nil {
  	log.Fatal(err)
  }

  credential, err := client.Beta.Organization.ClaudeTag.Bundles.Credentials.New(
  	context.Background(),
  	"capp_011CZkZjLP1cWxj5EtMmdgbq",
  	anthropic.BetaOrganizationClaudeTagBundleCredentialNewParams{
  		DisplayName:  "Customer records",
  		AllowedHosts: []string{"crm.example.com"},
  		Auth: anthropic.BetaClaudeTagBundleCredentialAuthParamUnion{
  			OfOAuth2JWTBearer: &anthropic.BetaClaudeTagBundleCredentialOAuth2JWTBearerAuthParam{
  				PrivateKey:    string(privateKey),
  				TokenEndpoint: "https://login.example.com/oauth2/token",
  				Issuer:        "crm-client",
  				Audience:      "https://login.example.com",
  			},
  		},
  	},
  )
  if err != nil {
  	log.Fatal(err)
  }

  fmt.Println(credential.ID)
  ```

  ```java Java
  import com.anthropic.models.beta.organization.claudetag.bundles.credentials.BetaClaudeTagBundleCredentialOAuth2JwtBearerAuthParam;
  import com.anthropic.models.beta.organization.claudetag.bundles.credentials.CredentialCreateParams;

  void main() throws IOException {
      AnthropicClient client = AnthropicOkHttpClient.fromEnv();

      var auth = BetaClaudeTagBundleCredentialOAuth2JwtBearerAuthParam.builder()
          .privateKey(Files.readString(Path.of("private-key.pem")))
          .tokenEndpoint("https://login.example.com/oauth2/token")
          .issuer("crm-client")
          .audience("https://login.example.com")
          .build();
      var params = CredentialCreateParams.builder()
          .displayName("Customer records")
          .addAllowedHost("crm.example.com")
          .auth(auth)
          .build();
      var credential = client.beta().organization().claudeTag().bundles().credentials()
          .create("capp_011CZkZjLP1cWxj5EtMmdgbq", params);

      IO.println(credential.id());
  }
  ```

  ```php PHP
  $client = new Client();

  $privateKey = file_get_contents('private-key.pem')
      ?: throw new \RuntimeException('Could not read the key file');

  $credential = $client->beta->organization->claudeTag->bundles->credentials->create(
      bundleID: 'capp_011CZkZjLP1cWxj5EtMmdgbq',
      displayName: 'Customer records',
      allowedHosts: ['crm.example.com'],
      auth: [
          'type' => 'oauth2_jwt_bearer',
          'privateKey' => $privateKey,
          'tokenEndpoint' => 'https://login.example.com/oauth2/token',
          'issuer' => 'crm-client',
          'audience' => 'https://login.example.com',
      ],
  );

  echo "{$credential->id}\n";
  ```

  ```ruby Ruby
  client = Anthropic::Client.new

  bundle_id = "capp_011CZkZjLP1cWxj5EtMmdgbq"
  credential = client.beta.organization.claude_tag.bundles.credentials.create(
    bundle_id,
    display_name: "Customer records",
    allowed_hosts: ["crm.example.com"],
    auth: {
      type: :oauth2_jwt_bearer,
      private_key: File.read("private-key.pem"),
      token_endpoint: "https://login.example.com/oauth2/token",
      issuer: "crm-client",
      audience: "https://login.example.com"
    }
  )

  puts credential.id
  ```

  ```rust Rust
  use anthropic::{
      Client,
      types::beta::organization::claude_tag::bundles::credentials::{
          BetaClaudeTagBundleCredentialOAuth2JwtBearerAuthParam, CredentialCreateParams,
      },
  };

  #[tokio::main]
  async fn main() -> anthropic::Result<()> {
      let client = Client::from_env()?;

      let private_key = tokio::fs::read_to_string("private-key.pem").await?;
      let auth = BetaClaudeTagBundleCredentialOAuth2JwtBearerAuthParam::builder()
          .private_key(private_key)
          .token_endpoint("https://login.example.com/oauth2/token")
          .issuer("crm-client")
          .audience("https://login.example.com")
          .build();
      let params = CredentialCreateParams::builder()
          .bundle_id("capp_011CZkZjLP1cWxj5EtMmdgbq")
          .display_name("Customer records")
          .allowed_hosts(["crm.example.com"])
          .auth(auth)
          .build();
      let credential = client
          .beta()
          .organization()
          .claude_tag()
          .bundles()
          .credentials()
          .create(params)
          .await?;

      println!("{}", credential.id);
      Ok(())
  }
  ```
</CodeGroup>

## Credential hosts and paths

A credential that you add applies when Claude’s request matches both its hosts and its path prefixes. The request must use HTTPS on port 443 and can use any method.

| Field | Example entry | What it matches |
| ----- | ----- | ----- |
| `allowed_hosts` | `api.example.com` | That host only |
| `allowed_hosts` | `*.example.com` | Every host under `example.com` at any depth, but not `example.com` itself |
| `path_prefixes` | `/v1/data` | Every path that starts with that text, including `/v1/data-2` |
| `path_prefixes` | `/v1/data/` | Paths under `/v1/data/`, but not `/v1/data` itself |

An empty `path_prefixes` (java, php: `pathPrefixes`; csharp, go: `PathPrefixes`) list matches every path. Sending JSON `null` stores an empty list.

The API refuses these entries:

* An IP address, a name with no dot, a host with a scheme or port, or `*` alone
* A `*.` entry that covers hosts of unrelated owners, such as `*.com` or `*.github.io`
* A host that no credential can reach, such as one of Anthropic’s own
* A host or wildcard that overlaps a [block entry](https://platform.claude.com/docs/en/manage-claude/claude-tag-api/domains#block) for port 443 in any of your Bundles, even for only some methods or paths
* A path prefix that is `/` alone or doesn’t start with `/`

Path prefixes don’t replace the service’s own permissions, so limit the secret at the service too.

Credentials don’t apply to [requests that domain entries don’t cover](https://platform.claude.com/docs/en/manage-claude/claude-tag-api/domain-rules#not-covered), even though the API accepts their hosts. In an [environment that Anthropic hosts](https://claude.com/docs/claude-tag/concepts/glossary#environment), these include requests to GitHub and from Claude’s fetch tool.

### Overlapping credentials

Adding or updating a credential returns `409` if it would create one of these overlaps within a Bundle:

* The credential has exactly the same hosts and path prefixes, in any order, as another that isn’t read-only.
* The credential covers a host that a read-only credential covers, whatever their paths.

The API accepts other overlaps, with these results for Claude’s requests:

* **Several credentials match:** Claude Tag sends the one that comes first in the [order of precedence](https://platform.claude.com/docs/en/manage-claude/claude-tag-api/domain-rules#order). If they’re at the same level, you can’t choose which.
* **A credential and an [allow entry](https://platform.claude.com/docs/en/manage-claude/claude-tag-api/domains#allow) match:** The [request can lose its credential](https://platform.claude.com/docs/en/manage-claude/claude-tag-api/domain-rules#allow-side-effects) in some channels, so don’t add an allow entry for the same requests.

## Credential updates

An update keeps each field that you leave out. Fields that you send have these results:

| Field | Result |
| ----- | ----- |
| `display_name` | Replaces the name |
| `allowed_hosts`, `path_prefixes` | Replaces the whole list |
| `auth` for `bearer` or `basic` | Replaces the whole object |
| `auth` for `gcp_service_account_key` or `oauth2_jwt_bearer` | Changes only the fields that you send in it, and `null` resets an optional field |

If you send `auth` (csharp, go: `Auth`), it must hold the credential’s `type`, which can’t change. To use another type, delete the credential and add another.

An update that does either of the following must send the secret, or it returns `400` with `credential_auth_required`:

* Lets the credential match requests that it didn’t match before, such as by adding or replacing a host
* Changes a setting in `auth` (csharp, go: `Auth`), such as `scope` (csharp, go: `Scope`) or `token_endpoint` (java, php: `tokenEndpoint`; csharp, go: `TokenEndpoint`)

The secret that you send replaces the stored one:

| Type | Secret to send in `auth` |
| ----- | ----- |
| `bearer` | `headers` with every header and its value |
| `basic` | `username` and `password` |
| `gcp_service_account_key` | `key` |
| `oauth2_jwt_bearer` | `private_key` |

## Read-only credentials

The API can read a credential whose `read_only` (java, php: `readOnly`; csharp, go: `ReadOnly`) is `true`, but an update or delete returns `400` with `credential_read_only`. People change and delete it in claude.ai. Read-only describes what this API can change, not what Claude can do.

A credential is read-only in these cases:

* Its `auth.type` isn’t one of the four [credential types](https://platform.claude.com/docs/en/manage-claude/claude-tag-api/credential-rules#types) that the API can add. Examples are `aws_sigv4` and `oauth2_authorization_code`.
* It has a setting that this API doesn’t have, such as a limit on HTTP methods, another port, or extra JWT claims.
* Claude can’t use it because it’s waiting for approval or isn’t enabled in claude.ai.

A change in claude.ai can make a credential that you added read-only. The API then can’t rotate its secret.

The API doesn’t show which paths a read-only credential matches. Its `path_prefixes` (java, php: `pathPrefixes`; csharp, go: `PathPrefixes`) is always `null` (python, rust: `None`; ruby, go: `nil`; java: `Optional.empty()`), so check its paths in claude.ai.

## Credential limits

You can add credentials until a Bundle holds 100, including any that people added. After that, adding one returns `400` with `credential_limit_exceeded`.

A request outside any of these limits returns `400` with no error code:

| Field | Limit |
| ----- | ----- |
| `display_name` | 255 characters |
| `allowed_hosts` | 1–100 entries |
| `path_prefixes` | 8 entries of up to 128 bytes each |
| `headers` | 1–16 entries |
| A header’s `name` | 128 bytes |
| A header’s `value` | 8,192 bytes |
| `username` | 1–512 bytes |
| `password` | 8,192 bytes |
| `key`, `private_key` | 65,536 bytes |
| `jwt_lifetime_seconds` | 1–3,600 |
| `token_endpoint`, `issuer`, `audience`, `subject`, `scope` | 4,096 bytes each |