---
title: Claude Tag domain fields and rules
url: https://platform.claude.com/docs/en/manage-claude/claude-tag-api/domain-rules
description: Endpoints and fields for a Bundle's domain entries, with the order of precedence and the requests that entries don't cover.
featureMetadata:
  status: beta
  betaHeader: experimental-claude-tag-2026-10-21
---

> **Beta:** The Claude Tag API is available to Claude Enterprise organizations only.

These fields and rules apply when you [manage a Claude Tag Bundle’s domains](https://platform.claude.com/docs/en/manage-claude/claude-tag-api/domains). For each error code and its fix, use [Claude Tag API troubleshooting](https://platform.claude.com/docs/en/manage-claude/claude-tag-api/troubleshooting#domain-errors).

## Domain endpoints

Each URL starts with `https://api.anthropic.com/v1/organizations/claude_tag/bundles/{bundle_id}`. Send an [Enterprise Admin API key](https://platform.claude.com/docs/en/manage-claude/claude-tag-api/rules-and-limits#scopes) and the [Claude Tag API headers](https://platform.claude.com/docs/en/manage-claude/claude-tag-api/rules-and-limits#clients-and-headers).

| Request | What it does |
| ----- | ----- |
| `POST /domains` | Adds a domain entry and returns it |
| `GET /domains` | Returns the Bundle’s domain entries as a [paginated list](https://platform.claude.com/docs/en/manage-claude/claude-tag-api/rules-and-limits#pagination) |
| `GET /domains/{domain_id}` | Returns one domain entry |
| `POST /domains/{domain_id}` | Updates a domain entry and returns it |
| `DELETE /domains/{domain_id}` | Deletes a domain entry and returns its ID in `bundle_domain_id` (java: `bundleDomainId`; php: `bundleDomainID`; csharp, go: `BundleDomainID`) |

## Domain entry fields

The API reference and error messages call a domain entry a Bundle Domain. A request that adds one takes these fields:

| Field | Type | Description |
| ----- | ----- | ----- |
| `match` (csharp, go: `Match`; rust: `request_match`) | Object | Required. The [match fields](https://platform.claude.com/docs/en/manage-claude/claude-tag-api/domain-rules#match), which select requests. |
| `action` (csharp, go: `Action`) | Object | Required. `{"type": "allow"}` for an allow entry or `{"type": "block"}` for a block entry. |

A domain entry in a response holds the same fields and these:

| Field | Type | Description |
| ----- | ----- | ----- |
| `type` (csharp, go: `Type`; java: `_type()`) | String | Always `bundle_domain`. |
| `id` (csharp, go: `ID`) | String | The entry’s ID, which starts with `apr_`. |
| `bundle_id` (java: `bundleId`; php: `bundleID`; csharp, go: `BundleID`) | String | The Bundle’s ID. |
| `match.condition` (csharp, go: `Match.Condition`; rust: `request_match.condition`) | String | An extra condition on the request in Common Expression Language (CEL). It’s `null` (python, rust: `None`; ruby: `nil`; java: `Optional.empty()`; go: `""`) if there is none. The API can’t set it. |
| `read_only` (java, php: `readOnly`; csharp, go: `ReadOnly`) | Boolean | `true` for a [read-only entry](https://platform.claude.com/docs/en/manage-claude/claude-tag-api/domain-rules#read-only). |
| `created_at` (java, php: `createdAt`; csharp, go: `CreatedAt`), `updated_at` (java, php: `updatedAt`; csharp, go: `UpdatedAt`) | RFC 3339 timestamp | When the entry was added and last changed. |

## Match fields

The fields that you can send in `match` (csharp, go: `Match`; rust: `request_match`) are lists. A domain entry matches a request that fits at least one item in every list. When you add an entry, a field that you leave out gets its default:

| Field | What it lists | Default for allow | Default for block |
| ----- | ----- | ----- | ----- |
| `hosts` (csharp, go: `Hosts`) | [Hosts](https://platform.claude.com/docs/en/manage-claude/claude-tag-api/domain-rules#hosts) | Required | Required |
| `ports` (csharp, go: `Ports`) | Port numbers from 1 to 65,535 | `443` | Every port |
| `methods` (csharp, go: `Methods`; ruby: `http_methods`) | [HTTP methods](https://platform.claude.com/docs/en/manage-claude/claude-tag-api/domain-rules#methods) | `GET`, `HEAD`, `OPTIONS` | Every method |
| `path_patterns` (java, php: `pathPatterns`; csharp, go: `PathPatterns`) | [Path patterns](https://platform.claude.com/docs/en/manage-claude/claude-tag-api/domain-rules#path-patterns) | Every path | Every path |

To match every method or path, send `null` for that field. To make a block entry match every port, set `ports` (csharp, go: `Ports`) to `null`. An allow entry’s ports must be a list. [Domain entry updates](https://platform.claude.com/docs/en/manage-claude/claude-tag-api/domain-rules#updates) has a sample.

In an [environment that Anthropic hosts](https://claude.com/docs/claude-tag/concepts/glossary#environment), an allow entry can’t give Claude access to these:

* HTTPS on a port other than 443
* A non-HTTP protocol, such as SSH
* A private network address

### Hosts

A host can’t have a scheme, port, or path. Write it in one of these forms:

| Form | What it matches |
| ----- | ----- |
| `example.com` | That host only |
| `*.example.com` | Every host under `example.com` at any depth, but not `example.com` itself |
| `*` | Every host |

You can use `*` only in an allow entry that has no other host. Before you do, read [Allow all hosts](https://claude.com/docs/claude-tag/admins/add-connections#allow-all-hosts) in the Claude Tag documentation.

The API refuses a name with no dot, such as `localhost`, and a wildcard over a top-level domain, such as `*.com`.

### HTTP methods

`methods` (csharp, go: `Methods`; ruby: `http_methods`) takes `GET`, `HEAD`, `POST`, `PUT`, `PATCH`, `DELETE`, and `OPTIONS`.

A block entry blocks only the methods that it lists. One that lists all seven still doesn’t block another method, such as `PROPFIND`. To block every method, set `methods` (csharp, go: `Methods`; ruby: `http_methods`) to `null`.

To let only some methods through, list them in an allow entry that names the host. Other methods still go through if a credential or another allow entry matches them.

### Path patterns

Each path pattern is an [RE2 regular expression](https://github.com/google/re2/wiki/Syntax), compared with the request’s decoded path without its query string.

A pattern can match anywhere in the path, so start it with `^` to match from the beginning:

| Pattern | What it matches |
| ----- | ----- |
| `/docs` | `/docs`, `/docs-old`, and `/private/docs/plan` |
| `^/docs/` | Paths under `/docs/`, but not `/docs` itself |

## Order of precedence

In an environment that Anthropic hosts, [Agent Proxy](https://claude.com/docs/claude-tag/concepts/glossary#agent-proxy) checks these levels in order. It stops at the first level that has a domain entry or a [Bundle credential](https://platform.claude.com/docs/en/manage-claude/claude-tag-api/credentials) that matches the request:

1. Bundles attached to the Slack channel, including by a rule in claude.ai that applies a Bundle in many channels.
2. Bundles attached to the channel’s workspace.
3. Bundles attached to your Slack defaults, which cover every workspace.
4. Bundles attached more widely, such as to your organization.

The result depends on what matches at that level:

* **A block entry:** The request is refused, even if an allow entry or a credential at the same level also matches.
* **Only an allow entry or a credential:** The request goes through.

If nothing matches the request, the result depends on its host:

* **A host that an allow entry limits to some methods or paths:** The request is refused. The entry can be at any of these levels. An entry for `*` or one limited only by port doesn’t count.
* **Any other host:** The request goes through only if the environment’s network access setting allows it.

This order has these exceptions:

* A request that an allow entry lets through [usually still gets a matching credential](https://platform.claude.com/docs/en/manage-claude/claude-tag-api/domain-rules#allow-side-effects) from a wider level.
* [Read-only entries](https://platform.claude.com/docs/en/manage-claude/claude-tag-api/domain-rules#read-only) can have a priority that the API doesn’t show.
* A channel with [channel-only access](https://claude.com/docs/claude-tag/admins/restrict-access#how-channel-only-works) can’t use credentials from its workspace or a wider level.

### Keeping a host blocked everywhere

Suppose a workspace’s Bundle blocks `api.example.com`. A channel can still reach that host if a Bundle attached to the channel allows it. To find every exception, check the following:

* The allow entries of each Bundle, including entries for `*` and `*.example.com`
* The credentials of each Bundle
* Each [channel’s own Bundle](https://platform.claude.com/docs/en/manage-claude/claude-tag-api/bundle-rules-and-limits#claude-tag-managed) in claude.ai, because the API can’t read it
* Each channel’s environment, which controls some [requests that domain entries don’t cover](https://platform.claude.com/docs/en/manage-claude/claude-tag-api/domain-rules#not-covered)

### When an allow entry takes access away

An allow entry can have these effects on requests that already work:

* **Requests that only the environment allowed can be refused:** By default, an allow entry limits its hosts to `GET`, `HEAD`, and `OPTIONS`. A `POST` request to one of them is then refused, unless another allow entry or a credential matches it.
* **Requests can lose their credential:** A request that matches both an allow entry and a credential usually gets the credential. In some channels, such as those with channel-only access, it can go out without it. Don’t add an allow entry for requests that a credential already matches.
* **Some tools can fail:** Agent Proxy decrypts requests to the entry’s hosts, which breaks client certificates and certificate pinning. For some Anthropic and GitHub hosts, such as `ghcr.io`, it also removes an `Authorization` header that Claude sets itself.

### Blocking part of a host

Block the whole host when you can. Blocking only some methods or paths has two drawbacks:

* **It’s less dependable:** The service might offer the same action through another method or path.
* **Some tools can fail:** Agent Proxy decrypts requests to the rest of the host, [as it does for an allow entry](https://platform.claude.com/docs/en/manage-claude/claude-tag-api/domain-rules#allow-side-effects).

## Requests that domain entries don’t cover

Domain entries apply only to requests that go through [Agent Proxy](https://claude.com/docs/claude-tag/concepts/glossary#agent-proxy). In an environment that Anthropic hosts, they don’t allow or block requests such as these:

| Request | What controls it |
| ----- | ----- |
| Pages that Claude opens with its fetch tool | The environment’s network access setting |
| Plain HTTP requests and some package installs | The environment’s network access setting |
| API requests and Git operations on GitHub | The [repositories that Claude can use](https://platform.claude.com/docs/en/manage-claude/claude-tag-bundle-repositories) |
| Web search | No network setting, because it runs on Anthropic’s servers |

To keep the fetch tool and plain HTTP requests from reaching a blocked host, you must also use an [environment that doesn’t allow the host](https://claude.com/docs/claude-tag/admins/add-connections#broad-web-access-through-the-environment).

### Self-hosted environments

In an environment that you host, domain entries apply only if its sessions send their requests through an Agent Proxy. For a proxy that you run, see [Self-hosted Agent Proxy](https://code.claude.com/docs/en/self-hosted-agent-proxy) in the Claude Code documentation.

## Domain entry updates

An update takes `match` (csharp, go: `Match`; rust: `request_match`), `action` (csharp, go: `Action`), or both, and follows these rules:

* **Fields that you leave out:** They keep their values, including fields inside `match` (csharp, go: `Match`; rust: `request_match`).
* **Lists that you send:** Each replaces the stored list.
* **Switching between allow and block:** Send `ports` (csharp, go: `Ports`), `methods` (csharp, go: `Methods`; ruby: `http_methods`), and `path_patterns` (java, php: `pathPatterns`; csharp, go: `PathPatterns`) in the same request as the new `action` (csharp, go: `Action`). Otherwise, the request returns `400` with no error code.
* **Sending back an entry that you read:** Send only `match` (csharp, go: `Match`; rust: `request_match`) and `action` (csharp, go: `Action`), and leave out `match.condition` (csharp, go: `Match.Condition`; rust: `request_match.condition`), which the API can’t set.

This request turns an allow entry into a block entry for every request to its hosts:

<CodeGroup>
  ```bash cURL
  curl -X POST "https://api.anthropic.com/v1/organizations/claude_tag/bundles/capp_011CZkZjLP1cWxj5EtMmdgbq/domains/apr_01Tk7mWb4XcQ9dF2yLs8Vn3e" \
    -H "content-type: application/json" \
    -H "x-api-key: $ANTHROPIC_API_KEY" \
    -H "anthropic-version: 2026-10-21" \
    -H "anthropic-beta: experimental-claude-tag-2026-10-21" \
    -d '{
      "match": {"ports": null, "methods": null, "path_patterns": null},
      "action": {"type": "block"}
    }'
  ```

  ```bash CLI
  ant beta:organization:claude-tag:bundles:domains update \
    --bundle-id capp_011CZkZjLP1cWxj5EtMmdgbq \
    --domain-id apr_01Tk7mWb4XcQ9dF2yLs8Vn3e \
    --match '{ports: null, methods: null, path_patterns: null}' \
    --action '{type: block}'
  ```

  ```python Python
  client = anthropic.Anthropic()

  domain = client.beta.organization.claude_tag.bundles.domains.update(
      "apr_01Tk7mWb4XcQ9dF2yLs8Vn3e",
      bundle_id="capp_011CZkZjLP1cWxj5EtMmdgbq",
      match={"ports": None, "methods": None, "path_patterns": None},
      action={"type": "block"},
  )

  print(domain.action.type)
  ```

  ```typescript TypeScript
  const client = new Anthropic();

  const domain = await client.beta.organization.claudeTag.bundles.domains.update(
    "apr_01Tk7mWb4XcQ9dF2yLs8Vn3e",
    {
      bundle_id: "capp_011CZkZjLP1cWxj5EtMmdgbq",
      match: { ports: null, methods: null, path_patterns: null },
      action: { type: "block" }
    }
  );

  console.log(domain.action.type);
  ```

  ```csharp C#
  using Anthropic.Models.Beta.Organization.ClaudeTag.Bundles.Domains;

  AnthropicClient client = new();

  var domain = await client.Beta.Organization.ClaudeTag.Bundles.Domains.Update(
      "apr_01Tk7mWb4XcQ9dF2yLs8Vn3e",
      new()
      {
          BundleID = "capp_011CZkZjLP1cWxj5EtMmdgbq",
          Match = new()
          {
              Ports = null,
              Methods = null,
              PathPatterns = null,
          },
          Action = new BetaClaudeTagBundleDomainBlock(),
      }
  );

  Console.WriteLine(domain.Action.Type);
  ```

  ```go Go
  client := anthropic.NewClient()

  domain, err := client.Beta.Organization.ClaudeTag.Bundles.Domains.Update(
  	context.Background(),
  	"apr_01Tk7mWb4XcQ9dF2yLs8Vn3e",
  	anthropic.BetaOrganizationClaudeTagBundleDomainUpdateParams{
  		BundleID: "capp_011CZkZjLP1cWxj5EtMmdgbq",
  		Match: anthropic.BetaClaudeTagBundleDomainMatchUpdateParam{
  			Ports:        param.NullSlice[[]int64](),
  			Methods:      param.NullSlice[[]anthropic.BetaClaudeTagBundleDomainMethod](),
  			PathPatterns: param.NullSlice[[]string](),
  		},
  		Action: anthropic.BetaClaudeTagBundleDomainActionUnionParam{
  			OfBlock: &anthropic.BetaClaudeTagBundleDomainBlockParam{},
  		},
  	},
  )
  if err != nil {
  	log.Fatal(err)
  }

  fmt.Println(domain.Action.Type)
  ```

  ```java Java
  import com.anthropic.models.beta.organization.claudetag.bundles.domains.BetaClaudeTagBundleDomainBlock;
  import com.anthropic.models.beta.organization.claudetag.bundles.domains.BetaClaudeTagBundleDomainMatchUpdate;
  import com.anthropic.models.beta.organization.claudetag.bundles.domains.DomainUpdateParams;

  void main() {
      AnthropicClient client = AnthropicOkHttpClient.fromEnv();

      var match = BetaClaudeTagBundleDomainMatchUpdate.builder()
          .ports(Optional.empty())
          .methods(Optional.empty())
          .pathPatterns(Optional.empty())
          .build();
      var params = DomainUpdateParams.builder()
          .bundleId("capp_011CZkZjLP1cWxj5EtMmdgbq")
          .match(match)
          .action(BetaClaudeTagBundleDomainBlock.builder().build())
          .build();
      var domain = client.beta().organization().claudeTag().bundles().domains()
          .update("apr_01Tk7mWb4XcQ9dF2yLs8Vn3e", params);

      IO.println(domain.action().type());
  }
  ```

  ```php PHP
  $client = new Client();

  $domain = $client->beta->organization->claudeTag->bundles->domains->update(
      domainID: 'apr_01Tk7mWb4XcQ9dF2yLs8Vn3e',
      bundleID: 'capp_011CZkZjLP1cWxj5EtMmdgbq',
      match: ['ports' => null, 'methods' => null, 'pathPatterns' => null],
      action: ['type' => 'block'],
  );

  echo "{$domain->action->type}\n";
  ```

  ```ruby Ruby
  client = Anthropic::Client.new

  bundle_id = "capp_011CZkZjLP1cWxj5EtMmdgbq"
  domain_id = "apr_01Tk7mWb4XcQ9dF2yLs8Vn3e"
  domain = client.beta.organization.claude_tag.bundles.domains.update(
    domain_id,
    bundle_id: bundle_id,
    match: { ports: nil, http_methods: nil, path_patterns: nil },
    action: { type: :block }
  )

  puts domain.action.type
  ```

  ```rust Rust
  use anthropic::{
      Client, Nullable,
      types::beta::organization::claude_tag::bundles::domains::{
          BetaClaudeTagBundleDomainAction, BetaClaudeTagBundleDomainMatchUpdate, DomainUpdateParams,
      },
  };

  #[tokio::main]
  async fn main() -> anthropic::Result<()> {
      // cargo add anthropic --features admin
      let client = Client::from_env()?;

      let every_request = BetaClaudeTagBundleDomainMatchUpdate::new()
          .ports(Nullable::Null)
          .methods(Nullable::Null)
          .path_patterns(Nullable::Null);
      let params = DomainUpdateParams::builder()
          .bundle_id("capp_011CZkZjLP1cWxj5EtMmdgbq")
          .domain_id("apr_01Tk7mWb4XcQ9dF2yLs8Vn3e")
          .request_match(every_request)
          .action(BetaClaudeTagBundleDomainAction::block())
          .build();
      let domain = client
          .beta()
          .organization()
          .claude_tag()
          .bundles()
          .domains()
          .update(params)
          .await?;

      println!("{}", domain.action.kind());
      Ok(())
  }
  ```
</CodeGroup>

## Read-only entries

The API can read a domain entry whose `read_only` (java, php: `readOnly`; csharp, go: `ReadOnly`) is `true`, but an update or delete returns `400` with [`domain_read_only`](https://platform.claude.com/docs/en/manage-claude/claude-tag-api/troubleshooting#domain-read-only). An entry is read-only if it has a setting that this API can’t set, such as these:

* A condition, which appears in `match.condition` (csharp, go: `Match.Condition`; rust: `request_match.condition`)
* Its own priority, which changes its place in the [order of precedence](https://platform.claude.com/docs/en/manage-claude/claude-tag-api/domain-rules#order)
* An approval requirement

An entry that requires approval appears as a block entry and refuses requests like one. No field tells it apart from other read-only block entries.

`read_only` (java, php: `readOnly`; csharp, go: `ReadOnly`) is unrelated to [Claude Tag read-only mode](https://platform.claude.com/docs/en/manage-claude/claude-tag-api/read-only-mode) and to the **Read-only** label in claude.ai. That label describes an entry’s allowed methods.

## Domain limits

You can add domain entries until a Bundle holds 500, including any that people added. A request to add another returns `400` with `domain_limit_exceeded`.

A request outside either of these limits returns `400` with no error code:

| Field | Limit |
| ----- | ----- |
| Each list in `match` | 1–100 items |
| Each path pattern | 1–1,024 bytes |