---
title: Claude Tag read-only mode rules
url: https://platform.claude.com/docs/en/manage-claude/claude-tag-api/read-only-mode-rules
description: The manual changes that claude.ai and Slack refuse while read-only mode is on, and the ones that they allow.
featureMetadata:
  status: beta
  betaHeader: experimental-claude-tag-2026-10-21
---

> **Beta:** The Claude Tag API is available to Claude Enterprise organizations only.

These rules apply to changes that people make in claude.ai and Slack while [Claude Tag read-only mode](https://platform.claude.com/docs/en/manage-claude/claude-tag-api/read-only-mode) is on. A refused change is refused even for an organization owner.

An allowed change can replace what you set through the API because the later change wins. While the mode is off, people can replace any setting or Bundle attachment.

## Setting changes

The rules for [Claude Tag settings](https://platform.claude.com/docs/en/manage-claude/claude-tag-api/setting-values#settings) cover channels, group direct messages, workspaces, and the Slack defaults (Claude Tag’s **Slack** page in claude.ai).

| Setting | Result of a change |
| ----- | ----- |
| Whether Claude is on (`enabled`) | Refused |
| [Guest policy](https://platform.claude.com/docs/en/manage-claude/claude-tag-api/setting-values#guest-policy) (`guest_policy`) | Refused |
| `instructions` or `model` | Refused, unless made in Slack on a [group direct message](https://platform.claude.com/docs/en/manage-claude/claude-tag-api/channel-rules#group-direct-messages) |
| Environment (`environment_id`) | Refused, except to start or stop using a [self-hosted runner pool](https://platform.claude.com/docs/en/manage-claude/claude-tag-api/setting-values#accepted-values) |
| [Reply mode](https://platform.claude.com/docs/en/manage-claude/claude-tag-api/setting-values#reply-mode) (`reply_mode`) | Allowed |
| A Claude Tag setting that the API doesn’t manage | Allowed for an organization owner and for other people who can save it on a channel |

## Channel changes

| Change | Result |
| ----- | ----- |
| Setting a channel up in claude.ai’s administrative settings | Refused |
| Removing a channel from Claude Tag | Refused, unless the channel has a [setting that stops the API from removing it](https://platform.claude.com/docs/en/manage-claude/claude-tag-api/channel-rules#cannot-remove) |
| Deleting a channel in Slack, which also removes it from Claude Tag | Allowed |

### Actions that still set up a channel

These allowed actions can [set up a channel](https://platform.claude.com/docs/en/manage-claude/claude-tag-api/channel-rules#set-up-and-ownership) as a side effect, so it appears in the API’s list of channels:

* Using Claude in the channel for the first time
* Saving an allowed setting on the channel
* Adding Claude to the channel in Slack, unless Claude is off there

Adding Claude can set up a Slack Connect channel (one shared with another organization) even where Claude is off. That happens if Claude can’t confirm that a full member of your organization added it. The channel then stores the guest policy `restrict`.

## Workspace changes

These rules cover Slack workspaces and [Enterprise Grids](https://platform.claude.com/docs/en/manage-claude/claude-tag-api/channel-rules#enterprise-grid).

| Change | Result |
| ----- | ----- |
| Making a new connection to a workspace or Grid | Allowed for an organization owner |
| Adding a workspace of a connected Grid by hand | Refused |
| Using Claude in a Grid workspace for the first time, which sets it up automatically | Allowed |
| Disconnecting a workspace or Grid in claude.ai | Refused |
| Uninstalling Claude’s Slack app, which can disconnect a workspace and [delete the workspace’s data](https://claude.com/docs/claude-tag/concepts/data-lifecycle#actions-in-slack) | Allowed |

## Bundle changes

Read-only mode doesn’t fully lock the access that [Claude Tag Bundles](https://platform.claude.com/docs/en/manage-claude/claude-tag-api/bundles) give. Each allowed change in this section can affect what Claude can use in a channel.

### What a Bundle holds

In claude.ai, people change what a Bundle holds, including its instructions, repositories, plugins, credentials, and domains.

| Change | Result |
| ----- | ----- |
| Creating a Bundle or changing what it holds | Allowed for an organization owner or a [Claude Tag admin](https://claude.com/docs/claude-tag/concepts/glossary#claude-tag-admin). [Some other people can make limited changes](https://platform.claude.com/docs/en/manage-claude/claude-tag-api/bundle-rules-and-limits#who-can-change). |
| Changing what a [channel’s own Bundle](https://platform.claude.com/docs/en/manage-claude/claude-tag-api/bundle-rules-and-limits#claude-tag-managed) holds | Also allowed for people who can edit the channel |
| Turning a Bundle into the [on-call Bundle](https://platform.claude.com/docs/en/manage-claude/claude-tag-api/bundle-rules-and-limits#on-call-bundle) or back into a normal one | Refused |

### Where a Bundle is attached

People can attach, detach, and delete the on-call Bundle and a channel’s own Bundle, wherever they’re attached. These rules apply to every other Bundle:

| Change | Result |
| ----- | ----- |
| Attaching or detaching it on a channel, group direct message, or workspace | Refused |
| Deleting it while it’s attached to a channel, group direct message, or workspace | Refused |
| Attaching or detaching it anywhere else, such as on the Slack defaults | Allowed |

Read-only mode doesn’t cover [channel rules](https://claude.com/docs/claude-tag/admins/attach-to-scope#attach-a-bundle-to-channels-by-name), which apply a Bundle in many channels at once. By setting one, a person can still give Claude a Bundle’s access in a channel.

## Changes that the API can’t make either

Some refused changes aren’t available through the API, whether the mode is on or off. To make one, an organization owner must [turn read-only mode off](https://platform.claude.com/docs/en/manage-claude/claude-tag-api/read-only-mode#turn-on) first. Examples include:

* Making a refused setting change on the Slack defaults
* Disconnecting a workspace or Grid
* Attaching a Bundle to a group direct message