---
title: Claude Tag setting values and inheritance
url: https://platform.claude.com/docs/en/manage-claude/claude-tag-api/setting-values
description: Each Claude Tag setting's values, name in claude.ai, rules for changes, inheritance, and sources.
featureMetadata:
  status: beta
  betaHeader: experimental-claude-tag-2026-10-21
---

> **Beta:** The Claude Tag API is available to Claude Enterprise organizations only.

## Settings

The [Claude Tag API](https://platform.claude.com/docs/en/manage-claude/claude-tag-api) has six settings. Each is optional in a request, and a response always holds all six.

(See `update.settings` on `beta/organization/claude_tag/slack_channels/update` in [the API reference](https://platform.claude.com/docs/en/api/beta/organization/claude_tag/slack_channels/update#update.settings).)

An organization owner changes the same settings in [Claude Tag settings](https://claude.ai/admin-settings/claude-tag), at **Organization settings > Claude Tag** in claude.ai. A channel’s page there uses these names:

| Setting | Name in claude.ai | Controls |
| ----- | ----- | ----- |
| `enabled` (csharp, go: `Enabled`) | **Enable Claude Tag in this channel** | Whether Claude is on |
| `instructions` (csharp, go: `Instructions`) | **Channel instructions** | Standing guidance that Claude reads in every session |
| `model` (csharp, go: `Model`) | **Model** | The default model for new and running sessions |
| `environment_id` (java: `environmentId`; php: `environmentID`; csharp, go: `EnvironmentID`) | **Environment** | Where sessions run |
| `guest_policy` (java, php: `guestPolicy`; csharp, go: `GuestPolicy`) | **How should Claude work in channels with guests** | What Claude does while a Slack guest is in the channel |
| `reply_mode` (java, php: `replyMode`; csharp, go: `ReplyMode`) | **How Claude participates** | How Claude takes part in the channel |

A [Bundle’s instructions](https://platform.claude.com/docs/en/manage-claude/claude-tag-api/bundles#instructions) (**Instructions** in claude.ai) are separate from these settings.

### Accepted values

| Setting | Accepts |
| ----- | ----- |
| `enabled` (csharp, go: `Enabled`) | A boolean |
| `instructions` (csharp, go: `Instructions`) | Text of at most 8,192 characters, after leading and trailing white space is trimmed |
| `model` (csharp, go: `Model`) | A [model ID](https://platform.claude.com/docs/en/models/overview) or a model line (such as `opus`) that your organization can use with Claude Tag, of at most 128 characters |
| `environment_id` (java: `environmentId`; php: `environmentID`; csharp, go: `EnvironmentID`) | The ID of an active environment (`env_`) or a self-hosted runner pool (`ccpool_`) |
| `guest_policy` (java, php: `guestPolicy`; csharp, go: `GuestPolicy`) | A [guest policy](https://platform.claude.com/docs/en/manage-claude/claude-tag-api/setting-values#guest-policy) object |
| `reply_mode` (java, php: `replyMode`; csharp, go: `ReplyMode`) | A [reply mode](https://platform.claude.com/docs/en/manage-claude/claude-tag-api/setting-values#reply-mode) object |

An environment or pool that your organization doesn’t have returns `404`, and an archived environment returns `400`. Separate rules apply to a [restricted pool](https://platform.claude.com/docs/en/manage-claude/claude-tag-api/setting-values#restricted-pools).

The API checks the model and the environment only when you write them. If either one changes later, responses keep returning the stored value.

### Rules for changes

[Update Slack Channel](https://platform.claude.com/docs/en/api/beta/organization/claude_tag/slack_channels/update) and [Update Slack Workspace](https://platform.claude.com/docs/en/api/beta/organization/claude_tag/slack_workspaces/update) require a `settings` (csharp, go: `Settings`) object, and [Set Up Slack Channel](https://platform.claude.com/docs/en/api/beta/organization/claude_tag/slack_channels/create) accepts one. These rules apply to it:

* **Left out:** The setting is unchanged.
* **Sent as `null`:** The API clears the setting, so the channel or workspace inherits it again. The [reply mode](https://platform.claude.com/docs/en/manage-claude/claude-tag-api/setting-values#reply-mode) and a [restricted pool](https://platform.claude.com/docs/en/manage-claude/claude-tag-api/setting-values#restricted-pools) have their own rules.
* **Blank instructions:** The API clears them.
* **Any value refused:** The API stores no setting in that request. A channel that the request set up stays set up.
* **Another change made while your request runs:** The API can return a [`409` conflict error](https://platform.claude.com/docs/en/manage-claude/claude-tag-api/troubleshooting#409), which usually means that it stored no setting.

For fixes, see [Settings and channel errors](https://platform.claude.com/docs/en/manage-claude/claude-tag-api/troubleshooting#settings-errors) in Claude Tag API troubleshooting.

## How each setting is inherited

Settings exist at these three levels, from nearest to broadest:

* The channel
* Its workspace
* Your organization’s Slack defaults, which an organization owner changes in claude.ai (mostly on the [**Slack** page](https://claude.ai/admin-settings/claude-tag/channels/slack)), not through the API

A [code channel](https://platform.claude.com/docs/en/manage-claude/claude-tag-api/setting-values#code-channels) or a [channel shared across an Enterprise Grid](https://platform.claude.com/docs/en/manage-claude/claude-tag-api/setting-values#grid-inheritance) can have one more level. The Claude Tag documentation calls a level a [Claude Tag scope](https://claude.com/docs/claude-tag/admins/customize).

Each setting is inherited on its own. For example, a channel can turn Claude on in a workspace that turns it off and still inherit the workspace’s model.

| Setting | Value that applies | If no level sets it |
| ----- | ----- | ----- |
| `enabled` | The nearest level’s | `true` |
| `instructions` | Every level’s text, joined broadest first with a blank line between | `null` |
| `model` | The nearest level’s | `null` (the product’s default model) |
| `environment_id` | The nearest level’s | `null` |
| `guest_policy` | The nearest level’s | `{"type": "restrict"}` |
| `reply_mode` | Only the channel’s own | `null` (see [When a channel stores no reply mode](https://platform.claude.com/docs/en/manage-claude/claude-tag-api/setting-values#no-reply-mode)) |

### Code channels

A code channel is one that was started from another channel, its parent. While the parent is a public channel in the same workspace, it’s a level between the code channel and the workspace. It contributes only the instructions and the environment.

### Channels shared across an Enterprise Grid

The same Slack channel can be set up under another workspace of its [Enterprise Grid](https://platform.claude.com/docs/en/manage-claude/claude-tag-api/channel-rules#enterprise-grid). If neither the channel nor its own workspace sets `enabled` (csharp, go: `Enabled`), a `true` stored for the channel under that other workspace overrides your Slack defaults. No other setting is inherited this way.

A read with inherited values returns that `true`. But in [channels shared across workspaces](https://claude.com/docs/claude-tag/admins/restrict-access#channels-shared-across-workspaces-in-your-enterprise-grid), Claude might follow your Slack defaults alone, which no response shows.

## Stored and inherited values

Every `GET` request that returns channels or workspaces takes the `include_inherited` (java, php: `includeInherited`; csharp, go: `IncludeInherited`) query parameter. Its value determines what the JSON response holds in `settings`:

| Value | Response holds |
| ----- | ----- |
| `false` (default) | What the channel or workspace stores, with `null` for each setting that it doesn’t |
| `true` | The [values that apply after inheritance](https://platform.claude.com/docs/en/manage-claude/claude-tag-api/audit#read-what-applies), so `enabled` and `guest_policy` are never `null` |

The response to a setup or an update always holds stored values. The parameter can cause these errors:

* **`400`:** Its value isn’t a boolean, or you sent it with a setup or an update.
* **`503`:** It’s `true` and the API can’t read a level. Send the request again.

## Sources

A channel or workspace object always holds `sources` (csharp, go: `Sources`), which names the level that each setting’s value comes from. [Audit Claude Tag settings](https://platform.claude.com/docs/en/manage-claude/claude-tag-api/audit#read-what-applies) shows a full response.

For every setting except instructions, the source depends on the read:

| Read | Source of a setting that’s set | Source of one that isn’t |
| ----- | ----- | ----- |
| Stored values | The channel or workspace itself | `null` |
| What applies | The level that sets it | `{"type": "default"}` |

### Source types

A source is an object such as `{"type": "slack_workspace", "slack_workspace_id": "slws_011CZkZnWa7xPc3uJfZe5LgT"}`. Where a type has an ID field, that field is never `null`.

| `type` | Value comes from | ID field |
| ----- | ----- | ----- |
| `slack_channel` | The channel | `slack_channel_id` |
| `slack_workspace` | The workspace or [settings stored on its Grid](https://platform.claude.com/docs/en/manage-claude/claude-tag-api/channel-rules#grid-settings) | `slack_workspace_id` |
| `slack_parent_channel` | The parent of a [code channel](https://platform.claude.com/docs/en/manage-claude/claude-tag-api/setting-values#code-channels) | `slack_channel_id` |
| `slack_grid_channel` | The same channel [under another Grid workspace](https://platform.claude.com/docs/en/manage-claude/claude-tag-api/setting-values#grid-inheritance) | `slack`, with Slack’s own `workspace_id` and `channel_id` |
| `slack_default` | Your Slack defaults | None |
| `default` | The built-in default | None |

### Instruction sources

The source for instructions is a list of every level that contributes text, broadest first. It’s empty when none does. In a read of stored values, it can name only the channel or workspace itself.

The list shows whose text comes first, not where one level’s text ends. To get one level’s own text, read its stored values. For the Slack defaults, look in claude.ai.

## Guest policy

The guest policy applies for everyone in the channel while a Slack guest is in it.

| Value | Name in claude.ai | What Claude does |
| ----- | ----- | ----- |
| `{"type": "allow"}` | **Full access** | Answers |
| `{"type": "restrict"}` | **Restrict** | Doesn’t answer |
| `{"type": "channel_only"}` | **Channel only** | Answers with only the Bundles attached to the channel itself |

These rules apply:

* **A change on a channel:** It can end the channel’s running sessions, even when Set Up Slack Channel makes the change. They end in the background, and the response doesn’t wait for them.
* **A change on a workspace:** It ends no session right away. In a channel that inherits the policy, a session can end when it next receives a message.
* **Availability:** If `channel_only` isn’t available to your organization, a request that sets it returns `400`.
* **Shared channels:** In channels shared through Slack Connect or across an Enterprise Grid, the policy’s [guest restrictions](https://claude.com/docs/claude-tag/admins/restrict-access#restrict-guest-channels) can apply even with no guest.

## Reply mode

The reply mode is an object such as `{"type": "mention_only"}`. [Control when Claude Tag responds](https://claude.com/docs/claude-tag/users/when-claude-responds) has the details of each mode.

| `type` | Name in claude.ai | What Claude does |
| ----- | ----- | ----- |
| `automatic` | **Respond automatically** | Reads the channel and replies when it can help, but can stop reading a quiet or busy channel on its own |
| `mention_only` | **Only when @-mentioned** | Replies when a person @-mentions it |
| `always_awake` | **Always awake** | Acts as under `automatic` but doesn’t stop reading the channel on its own |
| `thread` | **Start a thread session for every top-level message** | Starts a session in a thread under each new top-level message from a workspace member |

Two modes have exceptions:

* **`mention_only`:** Claude can reply with no mention in a thread that it’s already part of. In a [code channel](https://platform.claude.com/docs/en/manage-claude/claude-tag-api/setting-values#code-channels), it also replies to a person’s messages with no mention.
* **`thread`:** Some messages don’t start a session.

### Reply mode availability

The `always_awake` mode might not be available in a channel.

The `thread` mode might not be available to your organization, and it’s never available in these channels:

* A channel in which Claude hasn’t been used, even one that your request sets up
* A code channel
* A channel shared with another organization or across workspaces

Some channels can’t store any reply mode, which can include a [channel stored under a Grid’s ID](https://platform.claude.com/docs/en/manage-claude/claude-tag-api/channel-rules#grid-channels). They keep the mode that people choose in Slack.

### How reply mode differs from other settings

Reply mode differs in three ways:

* **Only a channel stores it:** It’s always `null` in a workspace’s JSON.
* **You can’t clear it:** To restore Claude’s default behavior, store `automatic`.
* **People also change it:** A mode that a person chooses in Slack or claude.ai replaces the stored one, even in [Claude Tag read-only mode](https://platform.claude.com/docs/en/manage-claude/claude-tag-api/read-only-mode).

### When a channel stores no reply mode

A channel that stores no reply mode has `null` in its JSON, with the source `default` in a read of what applies. Claude’s behavior then depends on what people did:

* **A person chose a mode in Slack that isn’t stored, such as before the channel was set up:** That mode still applies, and a later read can return it in place of `null`.
* **A person attached the channel to an [on-call setup](https://claude.com/docs/claude-tag/admins/setup-oncall) before Claude’s first use:** It can start at `always_awake`, and that person can pick another mode.
* **Neither:** Claude uses `automatic`.

### What a reply mode request returns

| You send | To | Result |
| ----- | ----- | ----- |
| `null` | A workspace or a channel that stores no reply mode | No change |
| `null` | A channel that stores a reply mode | `400` |
| A value other than `null` | A workspace or a channel that can’t store a reply mode | `400` |
| A string, or an object with no `type` or an unknown `type` | A channel or workspace | `400` |
| `always_awake` or `thread` | A channel where that mode isn’t available | `400`, unless the channel already stores that mode |

If the refused request also set the channel up, its `error_code` is [`slack_channel_set_up_settings_refused`](https://platform.claude.com/docs/en/manage-claude/claude-tag-api/troubleshooting#slack-channel-set-up-settings-refused). Otherwise, the `400` response has no `error_code`.

## Restricted runner pools

A restricted pool is a self-hosted runner pool that only some members may use. An organization owner moves a channel or workspace onto or off one in claude.ai.

| Request | Result |
| ----- | ----- |
| Read a level that’s on a restricted pool | The pool’s `ccpool_` ID, like any other |
| Resend that ID to the level that stores it | No change to the environment |
| Put a level on a pool that every member may use | Allowed |
| Put a level on a restricted pool | `400` with `runner_pool_restricted` |
| Change or clear the environment of a level on a restricted pool | `400` with `runner_pool_restricted` |

If a refused request also set the channel up, its `error_code` is `slack_channel_set_up_settings_refused` instead.